# Plugin Development Toolkit

A comprehensive toolkit for developing Claude Code plugins with expert guidance on hooks, MCP integration, plugin structure, and marketplace publishing.

## Overview

The plugin-dev toolkit provides seven specialized skills to help you build high-quality Claude Code plugins:

1. **hook-development** - Advanced hooks API and event-driven automation
2. **mcp-integration** - Model Context Protocol server integration
3. **plugin-structure** - Plugin organization and manifest configuration
4. **plugin-settings** - Configuration patterns using .claude/plugin-name.local.md files
5. **command-development** - Creating slash commands with frontmatter and arguments
6. **agent-development** - Creating autonomous agents with AI-assisted generation
7. **skill-development** - Creating skills with progressive disclosure and strong triggers

Each skill follows best practices with progressive disclosure: lean core documentation, detailed references, working examples, and utility scripts.

## Guided Workflow Command

### /plugin-dev:create-plugin

A comprehensive, end-to-end workflow command for creating plugins from scratch, similar to the feature-dev workflow.

**8-Phase Process:**
1. **Discovery** - Understand plugin purpose and requirements
2. **Component Planning** - Determine needed skills, commands, agents, hooks, MCP
3. **Detailed Design** - Specify each component and resolve ambiguities
4. **Structure Creation** - Set up directories and manifest
5. **Component Implementation** - Create each component using AI-assisted agents
6. **Validation** - Run plugin-validator and component-specific checks
7. **Testing** - Verify plugin works in Claude Code
8. **Documentation** - Finalize README and prepare for distribution

**Features:**
- Asks clarifying questions at each phase
- Loads relevant skills automatically
- Uses agent-creator for AI-assisted agent generation
- Runs validation utilities (validate-agent.sh, validate-hook-schema.sh, etc.)
- Follows plugin-dev's own proven patterns
- Guides through testing and verification

**Usage:**
```bash
/plugin-dev:create-plugin [optional description]

# Examples:
/plugin-dev:create-plugin
/plugin-dev:create-plugin A plugin for managing database migrations
```

Use this workflow for structured, high-quality plugin development from concept to completion.

## Skills

### 1. hook-development

**Trigger phrases:** "create a hook", "add a PreToolUse hook", "validate tool use", "implement prompt-based hooks", "${CLAUDE_PLUGIN_ROOT}", "block dangerous commands"

**What it covers:**
- Prompt-based hooks (recommended) with LLM decision-making
- Command hooks for deterministic validation
- All hook events: PreToolUse, PostToolUse, Stop, SubagentStop, SessionStart, SessionEnd, UserPromptSubmit, PreCompact, Notification
- Hook output formats and JSON schemas
- Security best practices and input validation
- ${CLAUDE_PLUGIN_ROOT} for portable paths

**Resources:**
- Core SKILL.md (1,619 words)
- 3 example hook scripts (validate-write, validate-bash, load-context)
- 3 reference docs: patterns, migration, advanced techniques
- 3 utility scripts: validate-hook-schema.sh, test-hook.sh, hook-linter.sh

**Use when:** Creating event-driven automation, validating operations, or enforcing policies in your plugin.

### 2. mcp-integration

**Trigger phrases:** "add MCP server", "integrate MCP", "configure .mcp.json", "Model Context Protocol", "stdio/SSE/HTTP server", "connect external service"

**What it covers:**
- MCP server configuration (.mcp.json vs plugin.json)
- All server types: stdio (local), SSE (hosted/OAuth), HTTP (REST), WebSocket (real-time)
- Environment variable expansion (${CLAUDE_PLUGIN_ROOT}, user vars)
- MCP tool naming and usage in commands/agents
- Authentication patterns: OAuth, tokens, env vars
- Integration patterns and performance optimization

**Resources:**
- Core SKILL.md (1,666 words)
- 3 example configurations (stdio, SSE, HTTP)
- 3 reference docs: server-types (~3,200w), authentication (~2,800w), tool-usage (~2,600w)

**Use when:** Integrating external services, APIs, databases, or tools into your plugin.

### 3. plugin-structure

**Trigger phrases:** "plugin structure", "plugin.json manifest", "auto-discovery", "component organization", "plugin directory layout"

**What it covers:**
- Standard plugin directory structure and auto-discovery
- plugin.json manifest format and all fields
- Component organization (commands, agents, skills, hooks)
- ${CLAUDE_PLUGIN_ROOT} usage throughout
- File naming conventions and best practices
- Minimal, standard, and advanced plugin patterns

**Resources:**
- Core SKILL.md (1,619 words)
- 3 example structures (minimal, standard, advanced)
- 2 reference docs: component-patterns, manifest-reference

**Use when:** Starting a new plugin, organizing components, or configuring the plugin manifest.

### 4. plugin-settings

**Trigger phrases:** "plugin settings", "store plugin configuration", ".local.md files", "plugin state files", "read YAML frontmatter", "per-project plugin settings"

**What it covers:**
- .claude/plugin-name.local.md pattern for configuration
- YAML frontmatter + markdown body structure
- Parsing techniques for bash scripts (sed, awk, grep patterns)
- Temporarily active hooks (flag files and quick-exit)
- Real-world examples from multi-agent-swarm and ralph-loop plugins
- Atomic file updates and validation
- Gitignore and lifecycle management

**Resources:**
- Core SKILL.md (1,623 words)
- 3 examples (read-settings hook, create-settings command, templates)
- 2 reference docs: parsing-techniques, real-world-examples
- 2 utility scripts: validate-settings.sh, parse-frontmatter.sh

**Use when:** Making plugins configurable, storing per-project state, or implementing user preferences.

### 5. command-development

**Trigger phrases:** "create a slash command", "add a command", "command frontmatter", "define command arguments", "organize commands"

**What it covers:**
- Slash command structure and markdown format
- YAML frontmatter fields (description, argument-hint, allowed-tools)
- Dynamic arguments and file references
- Bash execution for context
- Command organization and namespacing
- Best practices for command development

**Resources:**
- Core SKILL.md (1,535 words)
- Examples and reference documentation
- Command organization patterns

**Use when:** Creating slash commands, defining command arguments, or organizing plugin commands.

### 6. agent-development

**Trigger phrases:** "create an agent", "add an agent", "write a subagent", "agent frontmatter", "when to use description", "agent examples", "autonomous agent"

**What it covers:**
- Agent file structure (YAML frontmatter + system prompt)
- All frontmatter fields (name, description, model, color, tools)
- Description format with <example> blocks for reliable triggering
- System prompt design patterns (analysis, generation, validation, orchestration)
- AI-assisted agent generation using Claude Code's proven prompt
- Validation rules and best practices
- Complete production-ready agent examples

**Resources:**
- Core SKILL.md (1,438 words)
- 2 examples: agent-creation-prompt (AI-assisted workflow), complete-agent-examples (4 full agents)
- 3 reference docs: agent-creation-system-prompt (from Claude Code), system-prompt-design (~4,000w), triggering-examples (~2,500w)
- 1 utility script: validate-agent.sh

**Use when:** Creating autonomous agents, defining agent behavior, or implementing AI-assisted agent generation.

### 7. skill-development

**Trigger phrases:** "create a skill", "add a skill to plugin", "write a new skill", "improve skill description", "organize skill content"

**What it covers:**
- Skill structure (SKILL.md with YAML frontmatter)
- Progressive disclosure principle (metadata → SKILL.md → resources)
- Strong trigger descriptions with specific phrases
- Writing style (imperative/infinitive form, third person)
- Bundled resources organization (references/, examples/, scripts/)
- Skill creation workflow
- Based on skill-creator methodology adapted for Claude Code plugins

**Resources:**
- Core SKILL.md (1,232 words)
- References: skill-creator methodology, plugin-dev patterns
- Examples: Study plugin-dev's own skills as templates

**Use when:** Creating new skills for plugins or improving existing skill quality.


## Installation

Install from claude-code-marketplace:

```bash
/plugin install plugin-dev@claude-code-marketplace
```

Or for development, use directly:

```bash
cc --plugin-dir /path/to/plugin-dev
```

## Quick Start

### Creating Your First Plugin

1. **Plan your plugin structure:**
   - Ask: "What's the best directory structure for a plugin with commands and MCP integration?"
   - The plugin-structure skill will guide you

2. **Add MCP integration (if needed):**
   - Ask: "How do I add an MCP server for database access?"
   - The mcp-integration skill provides examples and patterns

3. **Implement hooks (if needed):**
   - Ask: "Create a PreToolUse hook that validates file writes"
   - The hook-development skill gives working examples and utilities


## Development Workflow

The plugin-dev toolkit supports your entire plugin development lifecycle:

```
┌─────────────────────┐
│  Design Structure   │  → plugin-structure skill
│  (manifest, layout) │
└──────────┬──────────┘
           │
┌──────────▼──────────┐
│  Add Components     │
│  (commands, agents, │  → All skills provide guidance
│   skills, hooks)    │
└──────────┬──────────┘
           │
┌──────────▼──────────┐
│  Integrate Services │  → mcp-integration skill
│  (MCP servers)      │
└──────────┬──────────┘
           │
┌──────────▼──────────┐
│  Add Automation     │  → hook-development skill
│  (hooks, validation)│     + utility scripts
└──────────┬──────────┘
           │
┌──────────▼──────────┐
│  Test & Validate    │  → hook-development utilities
│                     │     validate-hook-schema.sh
└──────────┬──────────┘     test-hook.sh
           │                 hook-linter.sh
```

## Features

### Progressive Disclosure

Each skill uses a three-level disclosure system:
1. **Metadata** (always loaded): Concise descriptions with strong triggers
2. **Core SKILL.md** (when triggered): Essential API reference (~1,500-2,000 words)
3. **References/Examples** (as needed): Detailed guides, patterns, and working code

This keeps Claude Code's context focused while providing deep knowledge when needed.

### Utility Scripts

The hook-development skill includes production-ready utilities:

```bash
# Validate hooks.json structure
./validate-hook-schema.sh hooks/hooks.json

# Test hooks before deployment
./test-hook.sh my-hook.sh test-input.json

# Lint hook scripts for best practices
./hook-linter.sh my-hook.sh
```

### Working Examples

Every skill provides working examples:
- **hook-development**: 3 complete hook scripts (bash, write validation, context loading)
- **mcp-integration**: 3 server configurations (stdio, SSE, HTTP)
- **plugin-structure**: 3 plugin layouts (minimal, standard, advanced)
- **plugin-settings**: 3 examples (read-settings hook, create-settings command, templates)
- **command-development**: 10 complete command examples (review, test, deploy, docs, etc.)

## Documentation Standards

All skills follow consistent standards:
- Third-person descriptions ("This skill should be used when...")
- Strong trigger phrases for reliable loading
- Imperative/infinitive form throughout
- Based on official Claude Code documentation
- Security-first approach with best practices

## Total Content

- **Core Skills**: ~11,065 words across 7 SKILL.md files
- **Reference Docs**: ~10,000+ words of detailed guides
- **Examples**: 12+ working examples (hook scripts, MCP configs, plugin layouts, settings files)
- **Utilities**: 6 production-ready validation/testing/parsing scripts

## Use Cases

### Building a Database Plugin

```
1. "What's the structure for a plugin with MCP integration?"
   → plugin-structure skill provides layout

2. "How do I configure an stdio MCP server for PostgreSQL?"
   → mcp-integration skill shows configuration

3. "Add a Stop hook to ensure connections close properly"
   → hook-development skill provides pattern

```

### Creating a Validation Plugin

```
1. "Create hooks that validate all file writes for security"
   → hook-development skill with examples

2. "Test my hooks before deploying"
   → Use validate-hook-schema.sh and test-hook.sh

3. "Organize my hooks and configuration files"
   → plugin-structure skill shows best practices

```

### Integrating External Services

```
1. "Add Asana MCP server with OAuth"
   → mcp-integration skill covers SSE servers

2. "Use Asana tools in my commands"
   → mcp-integration tool-usage reference

3. "Structure my plugin with commands and MCP"
   → plugin-structure skill provides patterns
```

## Best Practices

All skills emphasize:

✅ **Security First**
- Input validation in hooks
- HTTPS/WSS for MCP servers
- Environment variables for credentials
- Principle of least privilege

✅ **Portability**
- Use ${CLAUDE_PLUGIN_ROOT} everywhere
- Relative paths only
- Environment variable substitution

✅ **Testing**
- Validate configurations before deployment
- Test hooks with sample inputs
- Use debug mode (`claude --debug`)

✅ **Documentation**
- Clear README files
- Documented environment variables
- Usage examples

## Contributing

This plugin is part of the claude-code-marketplace. To contribute improvements:

1. Fork the marketplace repository
2. Make changes to plugin-dev/
3. Test locally with `cc --plugin-dir`
4. Create PR following marketplace-publishing guidelines

## Version

0.1.2 - Two MCP reference examples now run a bundled server instead of an npm package
0.1.1 - Initial release with seven comprehensive skills and three validation agents

## Author

Daisy Hollman (daisy@anthropic.com)

## License

MIT License - See repository for details

---

**Note:** This toolkit is designed to help you build high-quality plugins. The skills load automatically when you ask relevant questions, providing expert guidance exactly when you need it.
