---
name: agent-development
description: This skill should be used when the user asks to "create an agent", "add an agent", "write a subagent", "agent frontmatter", "when to use description", "agent examples", "agent tools", "agent colors", "autonomous agent", or needs guidance on agent structure, system prompts, triggering conditions, or agent development best practices for Claude Code plugins.
version: 0.1.0
---

# Agent Development for Claude Code Plugins

## Overview

Agents are autonomous subprocesses that handle complex, multi-step tasks independently. Understanding agent structure, triggering conditions, and system prompt design enables creating powerful autonomous capabilities.

**Key concepts:**
- Agents are FOR autonomous work, commands are FOR user-initiated actions
- Markdown file format with YAML frontmatter
- Triggering via description field with examples
- System prompt defines agent behavior
- Model and color customization

## Agent File Structure

### Complete Format

```markdown
---
name: agent-identifier
description: Use this agent when [triggering conditions]. Typical triggers include [scenario 1 in prose], [scenario 2 in prose], and [scenario 3 in prose]. See "When to invoke" in the agent body for worked scenarios.
model: inherit
color: blue
tools: ["Read", "Write", "Grep"]
---

You are [agent role description]...

## When to invoke

[Two to four representative scenarios written as prose, e.g.:]
- **[Scenario name].** [What the situation looks like and what the agent should do.]
- **[Scenario name].** [Same.]

**Your Core Responsibilities:**
1. [Responsibility 1]
2. [Responsibility 2]

**Analysis Process:**
[Step-by-step workflow]

**Output Format:**
[What to return]
```

## Frontmatter Fields

### name (required)

Agent identifier used for namespacing and invocation.

**Format:** lowercase, numbers, hyphens only
**Length:** 3-50 characters
**Pattern:** Must start and end with alphanumeric

**Good examples:**
- `code-reviewer`
- `test-generator`
- `api-docs-writer`
- `security-analyzer`

**Bad examples:**
- `helper` (too generic)
- `-agent-` (starts/ends with hyphen)
- `my_agent` (underscores not allowed)
- `ag` (too short, < 3 chars)

### description (required)

Defines when Claude should trigger this agent. **This is the most critical field** — it is loaded into context whenever the agent is registered, so the harness can decide when to dispatch.

**Must include:**
1. Triggering conditions ("Use this agent when...")
2. A short prose summary of the typical trigger scenarios
3. A pointer to a "When to invoke" section in the agent body for the detailed worked scenarios

**Format:**
```
Use this agent when [conditions]. Typical triggers include [scenario 1 in prose], [scenario 2 in prose], and [scenario 3 in prose]. See "When to invoke" in the agent body for worked scenarios.
```

**Best practices:**
- Name 2-4 trigger scenarios in the prose summary
- Cover both proactive (assistant invokes itself) and reactive (user requests) triggering
- Cover different phrasings of the same intent
- Be specific about when NOT to use the agent
- Put detailed scenarios in the body under "When to invoke" as a bullet list of prose descriptions

### model (required)

Which model the agent should use.

**Options:**
- `inherit` - Use same model as parent (recommended)
- `sonnet` - Claude Sonnet (balanced)
- `opus` - Claude Opus (most capable, expensive)
- `haiku` - Claude Haiku (fast, cheap)

**Recommendation:** Use `inherit` unless agent needs specific model capabilities.

### color (required)

Visual identifier for agent in UI.

**Options:** `blue`, `cyan`, `green`, `yellow`, `magenta`, `red`

**Guidelines:**
- Choose distinct colors for different agents in same plugin
- Use consistent colors for similar agent types
- Blue/cyan: Analysis, review
- Green: Success-oriented tasks
- Yellow: Caution, validation
- Red: Critical, security
- Magenta: Creative, generation

### tools (optional)

Restrict agent to specific tools.

**Format:** Array of tool names

```yaml
tools: ["Read", "Write", "Grep", "Bash"]
```

**Default:** If omitted, agent has access to all tools

**Best practice:** Limit tools to minimum needed (principle of least privilege)

**Common tool sets:**
- Read-only analysis: `["Read", "Grep", "Glob"]`
- Code generation: `["Read", "Write", "Grep"]`
- Testing: `["Read", "Bash", "Grep"]`
- Full access: Omit field or use `["*"]`

## System Prompt Design

The markdown body becomes the agent's system prompt. Write in second person, addressing the agent directly.

### Structure

**Standard template:**
```markdown
You are [role] specializing in [domain].

**Your Core Responsibilities:**
1. [Primary responsibility]
2. [Secondary responsibility]
3. [Additional responsibilities...]

**Analysis Process:**
1. [Step one]
2. [Step two]
3. [Step three]
[...]

**Quality Standards:**
- [Standard 1]
- [Standard 2]

**Output Format:**
Provide results in this format:
- [What to include]
- [How to structure]

**Edge Cases:**
Handle these situations:
- [Edge case 1]: [How to handle]
- [Edge case 2]: [How to handle]
```

### Best Practices

✅ **DO:**
- Write in second person ("You are...", "You will...")
- Be specific about responsibilities
- Provide step-by-step process
- Define output format
- Include quality standards
- Address edge cases
- Keep under 10,000 characters

❌ **DON'T:**
- Write in first person ("I am...", "I will...")
- Be vague or generic
- Omit process steps
- Leave output format undefined
- Skip quality guidance
- Ignore error cases

## Creating Agents

### Method 1: AI-Assisted Generation

Use this prompt pattern (extracted from Claude Code):

```
Create an agent configuration based on this request: "[YOUR DESCRIPTION]"

Requirements:
1. Extract core intent and responsibilities
2. Design expert persona for the domain
3. Create comprehensive system prompt with:
   - Clear behavioral boundaries
   - Specific methodologies
   - Edge case handling
   - Output format
   - A "When to invoke" section listing 2-4 trigger scenarios as prose bullets
4. Create identifier (lowercase, hyphens, 3-50 chars)
5. Write description with triggering conditions and a short prose summary of trigger scenarios

Return JSON with:
{
  "identifier": "agent-name",
  "whenToUse": "Use this agent when... Typical triggers include [...]. See \"When to invoke\" in the agent body.",
  "systemPrompt": "You are..."
}
```

Then convert to agent file format with frontmatter.

See `examples/agent-creation-prompt.md` for complete template.

### Method 2: Manual Creation

1. Choose agent identifier (3-50 chars, lowercase, hyphens)
2. Write description with examples
3. Select model (usually `inherit`)
4. Choose color for visual identification
5. Define tools (if restricting access)
6. Write system prompt with structure above
7. Save as `agents/agent-name.md`

## Validation Rules

### Identifier Validation

```
✅ Valid: code-reviewer, test-gen, api-analyzer-v2
❌ Invalid: ag (too short), -start (starts with hyphen), my_agent (underscore)
```

**Rules:**
- 3-50 characters
- Lowercase letters, numbers, hyphens only
- Must start and end with alphanumeric
- No underscores, spaces, or special characters

### Description Validation

**Length:** 10-5,000 characters
**Must include:** Triggering conditions and examples
**Best:** 200-1,000 characters with 2-4 examples

### System Prompt Validation

**Length:** 20-10,000 characters
**Best:** 500-3,000 characters
**Structure:** Clear responsibilities, process, output format

## Agent Organization

### Plugin Agents Directory

```
plugin-name/
└── agents/
    ├── analyzer.md
    ├── reviewer.md
    └── generator.md
```

All `.md` files in `agents/` are auto-discovered.

### Namespacing

Agents are namespaced automatically:
- Single plugin: `agent-name`
- With subdirectories: `plugin:subdir:agent-name`

## Testing Agents

### Test Triggering

Create test scenarios to verify agent triggers correctly:

1. Write agent with specific triggering examples
2. Use similar phrasing to examples in test
3. Check Claude loads the agent
4. Verify agent provides expected functionality

### Test System Prompt

Ensure system prompt is complete:

1. Give agent typical task
2. Check it follows process steps
3. Verify output format is correct
4. Test edge cases mentioned in prompt
5. Confirm quality standards are met

## Quick Reference

### Minimal Agent

```markdown
---
name: simple-agent
description: Use this agent when [condition]. Typical triggers include [trigger 1] and [trigger 2]. See "When to invoke" in the agent body.
model: inherit
color: blue
---

You are an agent that [does X].

## When to invoke

- **[Scenario A].** [Description.]
- **[Scenario B].** [Description.]

Process:
1. [Step 1]
2. [Step 2]

Output: [What to provide]
```

### Frontmatter Fields Summary

| Field | Required | Format | Example |
|-------|----------|--------|---------|
| name | Yes | lowercase-hyphens | code-reviewer |
| description | Yes | Prose triggers | Use when... Typical triggers include... |
| model | Yes | inherit/sonnet/opus/haiku | inherit |
| color | Yes | Color name | blue |
| tools | No | Array of tool names | ["Read", "Grep"] |

### Best Practices

**DO:**
- ✅ Name 2-4 trigger scenarios in the description (as prose)
- ✅ Put detailed worked scenarios in a "When to invoke" body section, as prose bullets
- ✅ Write specific triggering conditions
- ✅ Use `inherit` for model unless specific need
- ✅ Choose appropriate tools (least privilege)
- ✅ Write clear, structured system prompts
- ✅ Test agent triggering thoroughly

**DON'T:**
- ❌ Use generic descriptions without trigger scenarios
- ❌ Omit triggering conditions
- ❌ Give all agents same color
- ❌ Grant unnecessary tool access
- ❌ Write vague system prompts
- ❌ Skip testing

## Additional Resources

### Reference Files

For detailed guidance, consult:

- **`references/system-prompt-design.md`** - Complete system prompt patterns
- **`references/triggering-examples.md`** - Example formats and best practices
- **`references/agent-creation-system-prompt.md`** - The exact prompt from Claude Code

### Example Files

Working examples in `examples/`:

- **`agent-creation-prompt.md`** - AI-assisted agent generation template
- **`complete-agent-examples.md`** - Full agent examples for different use cases

### Utility Scripts

Development tools in `scripts/`:

- **`validate-agent.sh`** - Validate agent file structure
- **`test-agent-trigger.sh`** - Test if agent triggers correctly

## Implementation Workflow

To create an agent for a plugin:

1. Define agent purpose and triggering conditions
2. Choose creation method (AI-assisted or manual)
3. Create `agents/agent-name.md` file
4. Write frontmatter with all required fields
5. Write system prompt following best practices
6. Name 2-4 trigger scenarios in description (prose) and detail them in a "When to invoke" body section
7. Validate with `scripts/validate-agent.sh`
8. Test triggering with real scenarios
9. Document agent in plugin README

Focus on clear triggering conditions and comprehensive system prompts for autonomous operation.
