---
name: hook-development
description: This skill should be used when the user asks to "create a hook", "add a PreToolUse/PostToolUse/Stop hook", "validate tool use", "implement prompt-based hooks", "use ${CLAUDE_PLUGIN_ROOT}", "set up event-driven automation", "block dangerous commands", or mentions hook events (PreToolUse, PostToolUse, Stop, SubagentStop, SessionStart, SessionEnd, UserPromptSubmit, PreCompact, Notification). Provides comprehensive guidance for creating and implementing Claude Code plugin hooks with focus on advanced prompt-based hooks API.
version: 0.1.0
---

# Hook Development for Claude Code Plugins

## Overview

Hooks are event-driven automation scripts that execute in response to Claude Code events. Use hooks to validate operations, enforce policies, add context, and integrate external tools into workflows.

**Key capabilities:**
- Validate tool calls before execution (PreToolUse)
- React to tool results (PostToolUse)
- Enforce completion standards (Stop, SubagentStop)
- Load project context (SessionStart)
- Automate workflows across the development lifecycle

## Hook Types

### Prompt-Based Hooks (Recommended)

Use LLM-driven decision making for context-aware validation:

```json
{
  "type": "prompt",
  "prompt": "Evaluate if this tool use is appropriate: $TOOL_INPUT",
  "timeout": 30
}
```

**Supported events:** Stop, SubagentStop, UserPromptSubmit, PreToolUse

**Benefits:**
- Context-aware decisions based on natural language reasoning
- Flexible evaluation logic without bash scripting
- Better edge case handling
- Easier to maintain and extend

### Command Hooks

Execute bash commands for deterministic checks:

```json
{
  "type": "command",
  "command": "bash ${CLAUDE_PLUGIN_ROOT}/scripts/validate.sh",
  "timeout": 60
}
```

**Use for:**
- Fast deterministic validations
- File system operations
- External tool integrations
- Performance-critical checks

## Hook Configuration Formats

### Plugin hooks.json Format

**For plugin hooks** in `hooks/hooks.json`, use wrapper format:

```json
{
  "description": "Brief explanation of hooks (optional)",
  "hooks": {
    "PreToolUse": [...],
    "Stop": [...],
    "SessionStart": [...]
  }
}
```

**Key points:**
- `description` field is optional
- `hooks` field is required wrapper containing actual hook events
- This is the **plugin-specific format**

**Example:**
```json
{
  "description": "Validation hooks for code quality",
  "hooks": {
    "PreToolUse": [
      {
        "matcher": "Write",
        "hooks": [
          {
            "type": "command",
            "command": "${CLAUDE_PLUGIN_ROOT}/hooks/validate.sh"
          }
        ]
      }
    ]
  }
}
```

### Settings Format (Direct)

**For user settings** in `.claude/settings.json`, use direct format:

```json
{
  "PreToolUse": [...],
  "Stop": [...],
  "SessionStart": [...]
}
```

**Key points:**
- No wrapper - events directly at top level
- No description field
- This is the **settings format**

**Important:** The examples below show the hook event structure that goes inside either format. For plugin hooks.json, wrap these in `{"hooks": {...}}`.

## Hook Events

### PreToolUse

Execute before any tool runs. Use to approve, deny, or modify tool calls.

**Example (prompt-based):**
```json
{
  "PreToolUse": [
    {
      "matcher": "Write|Edit",
      "hooks": [
        {
          "type": "prompt",
          "prompt": "Validate file write safety. Check: system paths, credentials, path traversal, sensitive content. Return 'approve' or 'deny'."
        }
      ]
    }
  ]
}
```

**Output for PreToolUse:**
```json
{
  "hookSpecificOutput": {
    "permissionDecision": "allow|deny|ask",
    "updatedInput": {"field": "modified_value"}
  },
  "systemMessage": "Explanation for Claude"
}
```

### PostToolUse

Execute after tool completes. Use to react to results, provide feedback, or log.

**Example:**
```json
{
  "PostToolUse": [
    {
      "matcher": "Edit",
      "hooks": [
        {
          "type": "prompt",
          "prompt": "Analyze edit result for potential issues: syntax errors, security vulnerabilities, breaking changes. Provide feedback."
        }
      ]
    }
  ]
}
```

**Output behavior:**
- Exit 0: stdout shown in transcript
- Exit 2: stderr fed back to Claude
- systemMessage included in context

### Stop

Execute when main agent considers stopping. Use to validate completeness.

**Example:**
```json
{
  "Stop": [
    {
      "matcher": "*",
      "hooks": [
        {
          "type": "prompt",
          "prompt": "Verify task completion: tests run, build succeeded, questions answered. Return 'approve' to stop or 'block' with reason to continue."
        }
      ]
    }
  ]
}
```

**Decision output:**
```json
{
  "decision": "approve|block",
  "reason": "Explanation",
  "systemMessage": "Additional context"
}
```

### SubagentStop

Execute when subagent considers stopping. Use to ensure subagent completed its task.

Similar to Stop hook, but for subagents.

### UserPromptSubmit

Execute when user submits a prompt. Use to add context, validate, or block prompts.

**Example:**
```json
{
  "UserPromptSubmit": [
    {
      "matcher": "*",
      "hooks": [
        {
          "type": "prompt",
          "prompt": "Check if prompt requires security guidance. If discussing auth, permissions, or API security, return relevant warnings."
        }
      ]
    }
  ]
}
```

### SessionStart

Execute when Claude Code session begins. Use to load context and set environment.

**Example:**
```json
{
  "SessionStart": [
    {
      "matcher": "*",
      "hooks": [
        {
          "type": "command",
          "command": "bash ${CLAUDE_PLUGIN_ROOT}/scripts/load-context.sh"
        }
      ]
    }
  ]
}
```

**Special capability:** Persist environment variables using `$CLAUDE_ENV_FILE`:
```bash
echo "export PROJECT_TYPE=nodejs" >> "$CLAUDE_ENV_FILE"
```

See `examples/load-context.sh` for complete example.

### SessionEnd

Execute when session ends. Use for cleanup, logging, and state preservation.

### PreCompact

Execute before context compaction. Use to add critical information to preserve.

### Notification

Execute when Claude sends notifications. Use to react to user notifications.

## Hook Output Format

### Standard Output (All Hooks)

```json
{
  "continue": true,
  "suppressOutput": false,
  "systemMessage": "Message for Claude"
}
```

- `continue`: If false, halt processing (default true)
- `suppressOutput`: Hide output from transcript (default false)
- `systemMessage`: Message shown to Claude

### Exit Codes

- `0` - Success (stdout shown in transcript)
- `2` - Blocking error (stderr fed back to Claude)
- Other - Non-blocking error

## Hook Input Format

All hooks receive JSON via stdin with common fields:

```json
{
  "session_id": "abc123",
  "transcript_path": "/path/to/transcript.txt",
  "cwd": "/current/working/dir",
  "permission_mode": "ask|allow",
  "hook_event_name": "PreToolUse"
}
```

**Event-specific fields:**

- **PreToolUse/PostToolUse:** `tool_name`, `tool_input`, `tool_result`
- **UserPromptSubmit:** `user_prompt`
- **Stop/SubagentStop:** `reason`

Access fields in prompts using `$TOOL_INPUT`, `$TOOL_RESULT`, `$USER_PROMPT`, etc.

## Environment Variables

Available in all command hooks:

- `$CLAUDE_PROJECT_DIR` - Project root path
- `$CLAUDE_PLUGIN_ROOT` - Plugin directory (use for portable paths)
- `$CLAUDE_ENV_FILE` - SessionStart only: persist env vars here
- `$CLAUDE_CODE_REMOTE` - Set if running in remote context

**Always use ${CLAUDE_PLUGIN_ROOT} in hook commands for portability:**

```json
{
  "type": "command",
  "command": "bash ${CLAUDE_PLUGIN_ROOT}/scripts/validate.sh"
}
```

## Plugin Hook Configuration

In plugins, define hooks in `hooks/hooks.json`:

```json
{
  "PreToolUse": [
    {
      "matcher": "Write|Edit",
      "hooks": [
        {
          "type": "prompt",
          "prompt": "Validate file write safety"
        }
      ]
    }
  ],
  "Stop": [
    {
      "matcher": "*",
      "hooks": [
        {
          "type": "prompt",
          "prompt": "Verify task completion"
        }
      ]
    }
  ],
  "SessionStart": [
    {
      "matcher": "*",
      "hooks": [
        {
          "type": "command",
          "command": "bash ${CLAUDE_PLUGIN_ROOT}/scripts/load-context.sh",
          "timeout": 10
        }
      ]
    }
  ]
}
```

Plugin hooks merge with user's hooks and run in parallel.

## Matchers

### Tool Name Matching

**Exact match:**
```json
"matcher": "Write"
```

**Multiple tools:**
```json
"matcher": "Read|Write|Edit"
```

**Wildcard (all tools):**
```json
"matcher": "*"
```

**Regex patterns:**
```json
"matcher": "mcp__.*__delete.*"  // All MCP delete tools
```

**Note:** Matchers are case-sensitive.

### Common Patterns

```json
// All MCP tools
"matcher": "mcp__.*"

// Specific plugin's MCP tools
"matcher": "mcp__plugin_asana_.*"

// All file operations
"matcher": "Read|Write|Edit"

// Bash commands only
"matcher": "Bash"
```

## Security Best Practices

### Input Validation

Always validate inputs in command hooks:

```bash
#!/bin/bash
set -euo pipefail

input=$(cat)
tool_name=$(echo "$input" | jq -r '.tool_name')

# Validate tool name format
if [[ ! "$tool_name" =~ ^[a-zA-Z0-9_]+$ ]]; then
  echo '{"decision": "deny", "reason": "Invalid tool name"}' >&2
  exit 2
fi
```

### Path Safety

Check for path traversal and sensitive files:

```bash
file_path=$(echo "$input" | jq -r '.tool_input.file_path')

# Deny path traversal
if [[ "$file_path" == *".."* ]]; then
  echo '{"decision": "deny", "reason": "Path traversal detected"}' >&2
  exit 2
fi

# Deny sensitive files
if [[ "$file_path" == *".env"* ]]; then
  echo '{"decision": "deny", "reason": "Sensitive file"}' >&2
  exit 2
fi
```

See `examples/validate-write.sh` and `examples/validate-bash.sh` for complete examples.

### Quote All Variables

```bash
# GOOD: Quoted
echo "$file_path"
cd "$CLAUDE_PROJECT_DIR"

# BAD: Unquoted (injection risk)
echo $file_path
cd $CLAUDE_PROJECT_DIR
```

### Set Appropriate Timeouts

```json
{
  "type": "command",
  "command": "bash script.sh",
  "timeout": 10
}
```

**Defaults:** Command hooks (60s), Prompt hooks (30s)

## Performance Considerations

### Parallel Execution

All matching hooks run **in parallel**:

```json
{
  "PreToolUse": [
    {
      "matcher": "Write",
      "hooks": [
        {"type": "command", "command": "check1.sh"},  // Parallel
        {"type": "command", "command": "check2.sh"},  // Parallel
        {"type": "prompt", "prompt": "Validate..."}   // Parallel
      ]
    }
  ]
}
```

**Design implications:**
- Hooks don't see each other's output
- Non-deterministic ordering
- Design for independence

### Optimization

1. Use command hooks for quick deterministic checks
2. Use prompt hooks for complex reasoning
3. Cache validation results in temp files
4. Minimize I/O in hot paths

## Temporarily Active Hooks

Create hooks that activate conditionally by checking for a flag file or configuration:

**Pattern: Flag file activation**
```bash
#!/bin/bash
# Only active when flag file exists
FLAG_FILE="$CLAUDE_PROJECT_DIR/.enable-strict-validation"

if [ ! -f "$FLAG_FILE" ]; then
  # Flag not present, skip validation
  exit 0
fi

# Flag present, run validation
input=$(cat)
# ... validation logic ...
```

**Pattern: Configuration-based activation**
```bash
#!/bin/bash
# Check configuration for activation
CONFIG_FILE="$CLAUDE_PROJECT_DIR/.claude/plugin-config.json"

if [ -f "$CONFIG_FILE" ]; then
  enabled=$(jq -r '.strictMode // false' "$CONFIG_FILE")
  if [ "$enabled" != "true" ]; then
    exit 0  # Not enabled, skip
  fi
fi

# Enabled, run hook logic
input=$(cat)
# ... hook logic ...
```

**Use cases:**
- Enable strict validation only when needed
- Temporary debugging hooks
- Project-specific hook behavior
- Feature flags for hooks

**Best practice:** Document activation mechanism in plugin README so users know how to enable/disable temporary hooks.

## Hook Lifecycle and Limitations

### Hooks Load at Session Start

**Important:** Hooks are loaded when Claude Code session starts. Changes to hook configuration require restarting Claude Code.

**Cannot hot-swap hooks:**
- Editing `hooks/hooks.json` won't affect current session
- Adding new hook scripts won't be recognized
- Changing hook commands/prompts won't update
- Must restart Claude Code: exit and run `claude` again

**To test hook changes:**
1. Edit hook configuration or scripts
2. Exit Claude Code session
3. Restart: `claude` or `cc`
4. New hook configuration loads
5. Test hooks with `claude --debug`

### Hook Validation at Startup

Hooks are validated when Claude Code starts:
- Invalid JSON in hooks.json causes loading failure
- Missing scripts cause warnings
- Syntax errors reported in debug mode

Use `/hooks` command to review loaded hooks in current session.

## Debugging Hooks

### Enable Debug Mode

```bash
claude --debug
```

Look for hook registration, execution logs, input/output JSON, and timing information.

### Test Hook Scripts

Test command hooks directly:

```bash
echo '{"tool_name": "Write", "tool_input": {"file_path": "/test"}}' | \
  bash ${CLAUDE_PLUGIN_ROOT}/scripts/validate.sh

echo "Exit code: $?"
```

### Validate JSON Output

Ensure hooks output valid JSON:

```bash
output=$(./your-hook.sh < test-input.json)
echo "$output" | jq .
```

## Quick Reference

### Hook Events Summary

| Event | When | Use For |
|-------|------|---------|
| PreToolUse | Before tool | Validation, modification |
| PostToolUse | After tool | Feedback, logging |
| UserPromptSubmit | User input | Context, validation |
| Stop | Agent stopping | Completeness check |
| SubagentStop | Subagent done | Task validation |
| SessionStart | Session begins | Context loading |
| SessionEnd | Session ends | Cleanup, logging |
| PreCompact | Before compact | Preserve context |
| Notification | User notified | Logging, reactions |

### Best Practices

**DO:**
- ✅ Use prompt-based hooks for complex logic
- ✅ Use ${CLAUDE_PLUGIN_ROOT} for portability
- ✅ Validate all inputs in command hooks
- ✅ Quote all bash variables
- ✅ Set appropriate timeouts
- ✅ Return structured JSON output
- ✅ Test hooks thoroughly

**DON'T:**
- ❌ Use hardcoded paths
- ❌ Trust user input without validation
- ❌ Create long-running hooks
- ❌ Rely on hook execution order
- ❌ Modify global state unpredictably
- ❌ Log sensitive information

## Additional Resources

### Reference Files

For detailed patterns and advanced techniques, consult:

- **`references/patterns.md`** - Common hook patterns (8+ proven patterns)
- **`references/migration.md`** - Migrating from basic to advanced hooks
- **`references/advanced.md`** - Advanced use cases and techniques

### Example Hook Scripts

Working examples in `examples/`:

- **`validate-write.sh`** - File write validation example
- **`validate-bash.sh`** - Bash command validation example
- **`load-context.sh`** - SessionStart context loading example

### Utility Scripts

Development tools in `scripts/`:

- **`validate-hook-schema.sh`** - Validate hooks.json structure and syntax
- **`test-hook.sh`** - Test hooks with sample input before deployment
- **`hook-linter.sh`** - Check hook scripts for common issues and best practices

### External Resources

- **Official Docs**: https://docs.claude.com/en/docs/claude-code/hooks
- **Examples**: See security-guidance plugin in marketplace
- **Testing**: Use `claude --debug` for detailed logs
- **Validation**: Use `jq` to validate hook JSON output

## Implementation Workflow

To implement hooks in a plugin:

1. Identify events to hook into (PreToolUse, Stop, SessionStart, etc.)
2. Decide between prompt-based (flexible) or command (deterministic) hooks
3. Write hook configuration in `hooks/hooks.json`
4. For command hooks, create hook scripts
5. Use ${CLAUDE_PLUGIN_ROOT} for all file references
6. Validate configuration with `scripts/validate-hook-schema.sh hooks/hooks.json`
7. Test hooks with `scripts/test-hook.sh` before deployment
8. Test in Claude Code with `claude --debug`
9. Document hooks in plugin README

Focus on prompt-based hooks for most use cases. Reserve command hooks for performance-critical or deterministic checks.
