---
name: mcp-integration
description: This skill should be used when the user asks to "add MCP server", "integrate MCP", "configure MCP in plugin", "use .mcp.json", "set up Model Context Protocol", "connect external service", mentions "${CLAUDE_PLUGIN_ROOT} with MCP", or discusses MCP server types (SSE, stdio, HTTP, WebSocket). Provides comprehensive guidance for integrating Model Context Protocol servers into Claude Code plugins for external tool and service integration.
version: 0.1.0
---

# MCP Integration for Claude Code Plugins

## Overview

Model Context Protocol (MCP) enables Claude Code plugins to integrate with external services and APIs by providing structured tool access. Use MCP integration to expose external service capabilities as tools within Claude Code.

**Key capabilities:**
- Connect to external services (databases, APIs, file systems)
- Provide 10+ related tools from a single service
- Handle OAuth and complex authentication flows
- Bundle MCP servers with plugins for automatic setup

## MCP Server Configuration Methods

Plugins can bundle MCP servers in two ways:

### Method 1: Dedicated .mcp.json (Recommended)

Create `.mcp.json` at plugin root:

```json
{
  "database-tools": {
    "command": "${CLAUDE_PLUGIN_ROOT}/servers/db-server",
    "args": ["--config", "${CLAUDE_PLUGIN_ROOT}/config.json"],
    "env": {
      "DB_URL": "${DB_URL}"
    }
  }
}
```

**Benefits:**
- Clear separation of concerns
- Easier to maintain
- Better for multiple servers

### Method 2: Inline in plugin.json

Add `mcpServers` field to plugin.json:

```json
{
  "name": "my-plugin",
  "version": "1.0.0",
  "mcpServers": {
    "plugin-api": {
      "command": "${CLAUDE_PLUGIN_ROOT}/servers/api-server",
      "args": ["--port", "8080"]
    }
  }
}
```

**Benefits:**
- Single configuration file
- Good for simple single-server plugins

## MCP Server Types

### stdio (Local Process)

Execute local MCP servers as child processes. Best for local tools and custom servers.

**Configuration:**
```json
{
  "filesystem": {
    "command": "npx",
    "args": ["-y", "@modelcontextprotocol/server-filesystem", "/allowed/path"],
    "env": {
      "LOG_LEVEL": "debug"
    }
  }
}
```

**Use cases:**
- File system access
- Local database connections
- Custom MCP servers
- NPM-packaged MCP servers

**Process management:**
- Claude Code spawns and manages the process
- Communicates via stdin/stdout
- Terminates when Claude Code exits

### SSE (Server-Sent Events)

Connect to hosted MCP servers with OAuth support. Best for cloud services.

**Configuration:**
```json
{
  "hosted-service": {
    "type": "sse",
    "url": "https://mcp.example.com/sse"
  }
}
```

**Use cases:**
- Official hosted MCP servers (Asana, GitHub, etc.)
- Cloud services with MCP endpoints
- OAuth-based authentication
- No local installation needed

**Authentication:**
- OAuth flows handled automatically
- User prompted on first use
- Tokens managed by Claude Code

### HTTP (REST API)

Connect to RESTful MCP servers with token authentication.

**Configuration:**
```json
{
  "api-service": {
    "type": "http",
    "url": "https://api.example.com/mcp",
    "headers": {
      "Authorization": "Bearer ${API_TOKEN}",
      "X-Custom-Header": "value"
    }
  }
}
```

**Use cases:**
- REST API-based MCP servers
- Token-based authentication
- Custom API backends
- Stateless interactions

### WebSocket (Real-time)

Connect to WebSocket MCP servers for real-time bidirectional communication.

**Configuration:**
```json
{
  "realtime-service": {
    "type": "ws",
    "url": "wss://mcp.example.com/ws",
    "headers": {
      "Authorization": "Bearer ${TOKEN}"
    }
  }
}
```

**Use cases:**
- Real-time data streaming
- Persistent connections
- Push notifications from server
- Low-latency requirements

## Environment Variable Expansion

All MCP configurations support environment variable substitution:

**${CLAUDE_PLUGIN_ROOT}** - Plugin directory (always use for portability):
```json
{
  "command": "${CLAUDE_PLUGIN_ROOT}/servers/my-server"
}
```

**User environment variables** - From user's shell:
```json
{
  "env": {
    "API_KEY": "${MY_API_KEY}",
    "DATABASE_URL": "${DB_URL}"
  }
}
```

**Best practice:** Document all required environment variables in plugin README.

## MCP Tool Naming

When MCP servers provide tools, they're automatically prefixed:

**Format:** `mcp__plugin_<plugin-name>_<server-name>__<tool-name>`

**Example:**
- Plugin: `asana`
- Server: `asana`
- Tool: `create_task`
- **Full name:** `mcp__plugin_asana_asana__asana_create_task`

### Using MCP Tools in Commands

Pre-allow specific MCP tools in command frontmatter:

```markdown
---
allowed-tools: [
  "mcp__plugin_asana_asana__asana_create_task",
  "mcp__plugin_asana_asana__asana_search_tasks"
]
---
```

**Wildcard (use sparingly):**
```markdown
---
allowed-tools: ["mcp__plugin_asana_asana__*"]
---
```

**Best practice:** Pre-allow specific tools, not wildcards, for security.

## Lifecycle Management

**Automatic startup:**
- MCP servers start when plugin enables
- Connection established before first tool use
- Restart required for configuration changes

**Lifecycle:**
1. Plugin loads
2. MCP configuration parsed
3. Server process started (stdio) or connection established (SSE/HTTP/WS)
4. Tools discovered and registered
5. Tools available as `mcp__plugin_...__...`

**Viewing servers:**
Use `/mcp` command to see all servers including plugin-provided ones.

## Authentication Patterns

### OAuth (SSE/HTTP)

OAuth handled automatically by Claude Code:

```json
{
  "type": "sse",
  "url": "https://mcp.example.com/sse"
}
```

User authenticates in browser on first use. No additional configuration needed.

### Token-Based (Headers)

Static or environment variable tokens:

```json
{
  "type": "http",
  "url": "https://api.example.com",
  "headers": {
    "Authorization": "Bearer ${API_TOKEN}"
  }
}
```

Document required environment variables in README.

### Environment Variables (stdio)

Pass configuration to MCP server:

```json
{
  "command": "python",
  "args": ["-m", "my_mcp_server"],
  "env": {
    "DATABASE_URL": "${DB_URL}",
    "API_KEY": "${API_KEY}",
    "LOG_LEVEL": "info"
  }
}
```

## Integration Patterns

### Pattern 1: Simple Tool Wrapper

Commands use MCP tools with user interaction:

```markdown
# Command: create-item.md
---
allowed-tools: ["mcp__plugin_name_server__create_item"]
---

Steps:
1. Gather item details from user
2. Use mcp__plugin_name_server__create_item
3. Confirm creation
```

**Use for:** Adding validation or preprocessing before MCP calls.

### Pattern 2: Autonomous Agent

Agents use MCP tools autonomously:

```markdown
# Agent: data-analyzer.md

Analysis Process:
1. Query data via mcp__plugin_db_server__query
2. Process and analyze results
3. Generate insights report
```

**Use for:** Multi-step MCP workflows without user interaction.

### Pattern 3: Multi-Server Plugin

Integrate multiple MCP servers:

```json
{
  "github": {
    "type": "sse",
    "url": "https://mcp.github.com/sse"
  },
  "jira": {
    "type": "sse",
    "url": "https://mcp.jira.com/sse"
  }
}
```

**Use for:** Workflows spanning multiple services.

## Security Best Practices

### Use HTTPS/WSS

Always use secure connections:

```json
✅ "url": "https://mcp.example.com/sse"
❌ "url": "http://mcp.example.com/sse"
```

### Token Management

**DO:**
- ✅ Use environment variables for tokens
- ✅ Document required env vars in README
- ✅ Let OAuth flow handle authentication

**DON'T:**
- ❌ Hardcode tokens in configuration
- ❌ Commit tokens to git
- ❌ Share tokens in documentation

### Permission Scoping

Pre-allow only necessary MCP tools:

```markdown
✅ allowed-tools: [
  "mcp__plugin_api_server__read_data",
  "mcp__plugin_api_server__create_item"
]

❌ allowed-tools: ["mcp__plugin_api_server__*"]
```

## Error Handling

### Connection Failures

Handle MCP server unavailability:
- Provide fallback behavior in commands
- Inform user of connection issues
- Check server URL and configuration

### Tool Call Errors

Handle failed MCP operations:
- Validate inputs before calling MCP tools
- Provide clear error messages
- Check rate limiting and quotas

### Configuration Errors

Validate MCP configuration:
- Test server connectivity during development
- Validate JSON syntax
- Check required environment variables

## Performance Considerations

### Lazy Loading

MCP servers connect on-demand:
- Not all servers connect at startup
- First tool use triggers connection
- Connection pooling managed automatically

### Batching

Batch similar requests when possible:

```
# Good: Single query with filters
tasks = search_tasks(project="X", assignee="me", limit=50)

# Avoid: Many individual queries
for id in task_ids:
    task = get_task(id)
```

## Testing MCP Integration

### Local Testing

1. Configure MCP server in `.mcp.json`
2. Install plugin locally (`.claude-plugin/`)
3. Run `/mcp` to verify server appears
4. Test tool calls in commands
5. Check `claude --debug` logs for connection issues

### Validation Checklist

- [ ] MCP configuration is valid JSON
- [ ] Server URL is correct and accessible
- [ ] Required environment variables documented
- [ ] Tools appear in `/mcp` output
- [ ] Authentication works (OAuth or tokens)
- [ ] Tool calls succeed from commands
- [ ] Error cases handled gracefully

## Debugging

### Enable Debug Logging

```bash
claude --debug
```

Look for:
- MCP server connection attempts
- Tool discovery logs
- Authentication flows
- Tool call errors

### Common Issues

**Server not connecting:**
- Check URL is correct
- Verify server is running (stdio)
- Check network connectivity
- Review authentication configuration

**Tools not available:**
- Verify server connected successfully
- Check tool names match exactly
- Run `/mcp` to see available tools
- Restart Claude Code after config changes

**Authentication failing:**
- Clear cached auth tokens
- Re-authenticate
- Check token scopes and permissions
- Verify environment variables set

## Quick Reference

### MCP Server Types

| Type | Transport | Best For | Auth |
|------|-----------|----------|------|
| stdio | Process | Local tools, custom servers | Env vars |
| SSE | HTTP | Hosted services, cloud APIs | OAuth |
| HTTP | REST | API backends, token auth | Tokens |
| ws | WebSocket | Real-time, streaming | Tokens |

### Configuration Checklist

- [ ] Server type specified (stdio/SSE/HTTP/ws)
- [ ] Type-specific fields complete (command or url)
- [ ] Authentication configured
- [ ] Environment variables documented
- [ ] HTTPS/WSS used (not HTTP/WS)
- [ ] ${CLAUDE_PLUGIN_ROOT} used for paths

### Best Practices

**DO:**
- ✅ Use ${CLAUDE_PLUGIN_ROOT} for portable paths
- ✅ Document required environment variables
- ✅ Use secure connections (HTTPS/WSS)
- ✅ Pre-allow specific MCP tools in commands
- ✅ Test MCP integration before publishing
- ✅ Handle connection and tool errors gracefully

**DON'T:**
- ❌ Hardcode absolute paths
- ❌ Commit credentials to git
- ❌ Use HTTP instead of HTTPS
- ❌ Pre-allow all tools with wildcards
- ❌ Skip error handling
- ❌ Forget to document setup

## Additional Resources

### Reference Files

For detailed information, consult:

- **`references/server-types.md`** - Deep dive on each server type
- **`references/authentication.md`** - Authentication patterns and OAuth
- **`references/tool-usage.md`** - Using MCP tools in commands and agents

### Example Configurations

Working examples in `examples/`:

- **`stdio-server.json`** - Local stdio MCP server
- **`sse-server.json`** - Hosted SSE server with OAuth
- **`http-server.json`** - REST API with token auth

### External Resources

- **Official MCP Docs**: https://modelcontextprotocol.io/
- **Claude Code MCP Docs**: https://docs.claude.com/en/docs/claude-code/mcp
- **MCP SDK**: @modelcontextprotocol/sdk
- **Testing**: Use `claude --debug` and `/mcp` command

## Implementation Workflow

To add MCP integration to a plugin:

1. Choose MCP server type (stdio, SSE, HTTP, ws)
2. Create `.mcp.json` at plugin root with configuration
3. Use ${CLAUDE_PLUGIN_ROOT} for all file references
4. Document required environment variables in README
5. Test locally with `/mcp` command
6. Pre-allow MCP tools in relevant commands
7. Handle authentication (OAuth or tokens)
8. Test error cases (connection failures, auth errors)
9. Document MCP integration in plugin README

Focus on stdio for custom/local servers, SSE for hosted services with OAuth.
