# MCP Authentication Patterns

Complete guide to authentication methods for MCP servers in Claude Code plugins.

## Overview

MCP servers support multiple authentication methods depending on the server type and service requirements. Choose the method that best matches your use case and security requirements.

## OAuth (Automatic)

### How It Works

Claude Code automatically handles the complete OAuth 2.0 flow for SSE and HTTP servers:

1. User attempts to use MCP tool
2. Claude Code detects authentication needed
3. Opens browser for OAuth consent
4. User authorizes in browser
5. Tokens stored securely by Claude Code
6. Automatic token refresh

### Configuration

```json
{
  "service": {
    "type": "sse",
    "url": "https://mcp.example.com/sse"
  }
}
```

No additional auth configuration needed! Claude Code handles everything.

### Supported Services

**Known OAuth-enabled MCP servers:**
- GitHub (when available)
- Google services (when available)
- Custom OAuth servers

### OAuth Scopes

OAuth scopes are determined by the MCP server. Users see required scopes during the consent flow.

**Document required scopes in your README:**
```markdown
## Authentication

This plugin requires the following Asana permissions:
- Read tasks and projects
- Create and update tasks
- Access workspace data
```

### Token Storage

Tokens are stored securely by Claude Code:
- Not accessible to plugins
- Encrypted at rest
- Automatic refresh
- Cleared on sign-out

### Troubleshooting OAuth

**Authentication loop:**
- Clear cached tokens (sign out and sign in)
- Check OAuth redirect URLs
- Verify server OAuth configuration

**Scope issues:**
- User may need to re-authorize for new scopes
- Check server documentation for required scopes

**Token expiration:**
- Claude Code auto-refreshes
- If refresh fails, prompts re-authentication

## Token-Based Authentication

### Bearer Tokens

Most common for HTTP and WebSocket servers.

**Configuration:**
```json
{
  "api": {
    "type": "http",
    "url": "https://api.example.com/mcp",
    "headers": {
      "Authorization": "Bearer ${API_TOKEN}"
    }
  }
}
```

**Environment variable:**
```bash
export API_TOKEN="your-secret-token-here"
```

### API Keys

Alternative to Bearer tokens, often in custom headers.

**Configuration:**
```json
{
  "api": {
    "type": "http",
    "url": "https://api.example.com/mcp",
    "headers": {
      "X-API-Key": "${API_KEY}",
      "X-API-Secret": "${API_SECRET}"
    }
  }
}
```

### Custom Headers

Services may use custom authentication headers.

**Configuration:**
```json
{
  "service": {
    "type": "sse",
    "url": "https://mcp.example.com/sse",
    "headers": {
      "X-Auth-Token": "${AUTH_TOKEN}",
      "X-User-ID": "${USER_ID}",
      "X-Tenant-ID": "${TENANT_ID}"
    }
  }
}
```

### Documenting Token Requirements

Always document in your README:

```markdown
## Setup

### Required Environment Variables

Set these environment variables before using the plugin:

\`\`\`bash
export API_TOKEN="your-token-here"
export API_SECRET="your-secret-here"
\`\`\`

### Obtaining Tokens

1. Visit https://api.example.com/tokens
2. Create a new API token
3. Copy the token and secret
4. Set environment variables as shown above

### Token Permissions

The API token needs the following permissions:
- Read access to resources
- Write access for creating items
- Delete access (optional, for cleanup operations)
\`\`\`
```

## Environment Variable Authentication (stdio)

### Passing Credentials to Server

For stdio servers, pass credentials via environment variables:

```json
{
  "database": {
    "command": "python",
    "args": ["-m", "mcp_server_db"],
    "env": {
      "DATABASE_URL": "${DATABASE_URL}",
      "DB_USER": "${DB_USER}",
      "DB_PASSWORD": "${DB_PASSWORD}"
    }
  }
}
```

### User Environment Variables

```bash
# User sets these in their shell
export DATABASE_URL="postgresql://localhost/mydb"
export DB_USER="myuser"
export DB_PASSWORD="mypassword"
```

### Documentation Template

```markdown
## Database Configuration

Set these environment variables:

\`\`\`bash
export DATABASE_URL="postgresql://host:port/database"
export DB_USER="username"
export DB_PASSWORD="password"
\`\`\`

Or create a `.env` file (add to `.gitignore`):

\`\`\`
DATABASE_URL=postgresql://localhost:5432/mydb
DB_USER=myuser
DB_PASSWORD=mypassword
\`\`\`

Load with: \`source .env\` or \`export $(cat .env | xargs)\`
\`\`\`
```

## Dynamic Headers

### Headers Helper Script

For tokens that change or expire, use a helper script:

```json
{
  "api": {
    "type": "sse",
    "url": "https://api.example.com",
    "headersHelper": "${CLAUDE_PLUGIN_ROOT}/scripts/get-headers.sh"
  }
}
```

**Script (get-headers.sh):**
```bash
#!/bin/bash
# Generate dynamic authentication headers

# Fetch fresh token
TOKEN=$(get-fresh-token-from-somewhere)

# Output JSON headers
cat <<EOF
{
  "Authorization": "Bearer $TOKEN",
  "X-Timestamp": "$(date -Iseconds)"
}
EOF
```

### Use Cases for Dynamic Headers

- Short-lived tokens that need refresh
- Tokens with HMAC signatures
- Time-based authentication
- Dynamic tenant/workspace selection

## Security Best Practices

### DO

✅ **Use environment variables:**
```json
{
  "headers": {
    "Authorization": "Bearer ${API_TOKEN}"
  }
}
```

✅ **Document required variables in README**

✅ **Use HTTPS/WSS always**

✅ **Implement token rotation**

✅ **Store tokens securely (env vars, not files)**

✅ **Let OAuth handle authentication when available**

### DON'T

❌ **Hardcode tokens:**
```json
{
  "headers": {
    "Authorization": "Bearer sk-abc123..."  // NEVER!
  }
}
```

❌ **Commit tokens to git**

❌ **Share tokens in documentation**

❌ **Use HTTP instead of HTTPS**

❌ **Store tokens in plugin files**

❌ **Log tokens or sensitive headers**

## Multi-Tenancy Patterns

### Workspace/Tenant Selection

**Via environment variable:**
```json
{
  "api": {
    "type": "http",
    "url": "https://api.example.com/mcp",
    "headers": {
      "Authorization": "Bearer ${API_TOKEN}",
      "X-Workspace-ID": "${WORKSPACE_ID}"
    }
  }
}
```

**Via URL:**
```json
{
  "api": {
    "type": "http",
    "url": "https://${TENANT_ID}.api.example.com/mcp"
  }
}
```

### Per-User Configuration

Users set their own workspace:

```bash
export WORKSPACE_ID="my-workspace-123"
export TENANT_ID="my-company"
```

## Authentication Troubleshooting

### Common Issues

**401 Unauthorized:**
- Check token is set correctly
- Verify token hasn't expired
- Check token has required permissions
- Ensure header format is correct

**403 Forbidden:**
- Token valid but lacks permissions
- Check scope/permissions
- Verify workspace/tenant ID
- May need admin approval

**Token not found:**
```bash
# Check environment variable is set
echo $API_TOKEN

# If empty, set it
export API_TOKEN="your-token"
```

**Token in wrong format:**
```json
// Correct
"Authorization": "Bearer sk-abc123"

// Wrong
"Authorization": "sk-abc123"
```

### Debugging Authentication

**Enable debug mode:**
```bash
claude --debug
```

Look for:
- Authentication header values (sanitized)
- OAuth flow progress
- Token refresh attempts
- Authentication errors

**Test authentication separately:**
```bash
# Test HTTP endpoint
curl -H "Authorization: Bearer $API_TOKEN" \
     https://api.example.com/mcp/health

# Should return 200 OK
```

## Migration Patterns

### From Hardcoded to Environment Variables

**Before:**
```json
{
  "headers": {
    "Authorization": "Bearer sk-hardcoded-token"
  }
}
```

**After:**
```json
{
  "headers": {
    "Authorization": "Bearer ${API_TOKEN}"
  }
}
```

**Migration steps:**
1. Add environment variable to plugin README
2. Update configuration to use ${VAR}
3. Test with variable set
4. Remove hardcoded value
5. Commit changes

### From Basic Auth to OAuth

**Before:**
```json
{
  "headers": {
    "Authorization": "Basic ${BASE64_CREDENTIALS}"
  }
}
```

**After:**
```json
{
  "type": "sse",
  "url": "https://mcp.example.com/sse"
}
```

**Benefits:**
- Better security
- No credential management
- Automatic token refresh
- Scoped permissions

## Advanced Authentication

### Mutual TLS (mTLS)

Some enterprise services require client certificates.

**Not directly supported in MCP configuration.**

**Workaround:** Wrap in stdio server that handles mTLS:

```json
{
  "secure-api": {
    "command": "${CLAUDE_PLUGIN_ROOT}/servers/mtls-wrapper",
    "args": ["--cert", "${CLIENT_CERT}", "--key", "${CLIENT_KEY}"],
    "env": {
      "API_URL": "https://secure.example.com"
    }
  }
}
```

### JWT Tokens

Generate JWT tokens dynamically with headers helper:

```bash
#!/bin/bash
# generate-jwt.sh

# Generate JWT (using library or API call)
JWT=$(generate-jwt-token)

echo "{\"Authorization\": \"Bearer $JWT\"}"
```

```json
{
  "headersHelper": "${CLAUDE_PLUGIN_ROOT}/scripts/generate-jwt.sh"
}
```

### HMAC Signatures

For APIs requiring request signing:

```bash
#!/bin/bash
# generate-hmac.sh

TIMESTAMP=$(date -Iseconds)
SIGNATURE=$(echo -n "$TIMESTAMP" | openssl dgst -sha256 -hmac "$SECRET_KEY" | cut -d' ' -f2)

cat <<EOF
{
  "X-Timestamp": "$TIMESTAMP",
  "X-Signature": "$SIGNATURE",
  "X-API-Key": "$API_KEY"
}
EOF
```

## Best Practices Summary

### For Plugin Developers

1. **Prefer OAuth** when service supports it
2. **Use environment variables** for tokens
3. **Document all required variables** in README
4. **Provide setup instructions** with examples
5. **Never commit credentials**
6. **Use HTTPS/WSS only**
7. **Test authentication thoroughly**

### For Plugin Users

1. **Set environment variables** before using plugin
2. **Keep tokens secure** and private
3. **Rotate tokens regularly**
4. **Use different tokens** for dev/prod
5. **Don't commit .env files** to git
6. **Review OAuth scopes** before authorizing

## Conclusion

Choose the authentication method that matches your MCP server's requirements:
- **OAuth** for cloud services (easiest for users)
- **Bearer tokens** for API services
- **Environment variables** for stdio servers
- **Dynamic headers** for complex auth flows

Always prioritize security and provide clear setup documentation for users.
