# MCP Server Types: Deep Dive

Complete reference for all MCP server types supported in Claude Code plugins.

## stdio (Standard Input/Output)

### Overview

Execute local MCP servers as child processes with communication via stdin/stdout. Best choice for local tools, custom servers, and NPM packages.

### Configuration

**Basic:**
```json
{
  "my-server": {
    "command": "node",
    "args": ["${CLAUDE_PLUGIN_ROOT}/servers/my-server.js"]
  }
}
```

**With environment:**
```json
{
  "my-server": {
    "command": "${CLAUDE_PLUGIN_ROOT}/servers/custom-server",
    "args": ["--config", "${CLAUDE_PLUGIN_ROOT}/config.json"],
    "env": {
      "API_KEY": "${MY_API_KEY}",
      "LOG_LEVEL": "debug",
      "DATABASE_URL": "${DB_URL}"
    }
  }
}
```

### Process Lifecycle

1. **Startup**: Claude Code spawns process with `command` and `args`
2. **Communication**: JSON-RPC messages via stdin/stdout
3. **Lifecycle**: Process runs for entire Claude Code session
4. **Shutdown**: Process terminated when Claude Code exits

### Use Cases

**NPM Packages:**
```json
{
  "filesystem": {
    "command": "npx",
    "args": ["-y", "@modelcontextprotocol/server-filesystem", "/path"]
  }
}
```

**Custom Scripts:**
```json
{
  "custom": {
    "command": "${CLAUDE_PLUGIN_ROOT}/servers/my-server.js",
    "args": ["--verbose"]
  }
}
```

**Python Servers:**
```json
{
  "python-server": {
    "command": "python",
    "args": ["-m", "my_mcp_server"],
    "env": {
      "PYTHONUNBUFFERED": "1"
    }
  }
}
```

### Best Practices

1. **Use absolute paths or ${CLAUDE_PLUGIN_ROOT}**
2. **Set PYTHONUNBUFFERED for Python servers**
3. **Pass configuration via args or env, not stdin**
4. **Handle server crashes gracefully**
5. **Log to stderr, not stdout (stdout is for MCP protocol)**

### Troubleshooting

**Server won't start:**
- Check command exists and is executable
- Verify file paths are correct
- Check permissions
- Review `claude --debug` logs

**Communication fails:**
- Ensure server uses stdin/stdout correctly
- Check for stray print/console.log statements
- Verify JSON-RPC format

## SSE (Server-Sent Events)

### Overview

Connect to hosted MCP servers via HTTP with server-sent events for streaming. Best for cloud services and OAuth authentication.

### Configuration

**Basic:**
```json
{
  "hosted-service": {
    "type": "sse",
    "url": "https://mcp.example.com/sse"
  }
}
```

**With headers:**
```json
{
  "service": {
    "type": "sse",
    "url": "https://mcp.example.com/sse",
    "headers": {
      "X-API-Version": "v1",
      "X-Client-ID": "${CLIENT_ID}"
    }
  }
}
```

### Connection Lifecycle

1. **Initialization**: HTTP connection established to URL
2. **Handshake**: MCP protocol negotiation
3. **Streaming**: Server sends events via SSE
4. **Requests**: Client sends HTTP POST for tool calls
5. **Reconnection**: Automatic reconnection on disconnect

### Authentication

**OAuth (Automatic):**
```json
{
  "hosted-service": {
    "type": "sse",
    "url": "https://mcp.example.com/sse"
  }
}
```

Claude Code handles OAuth flow:
1. User prompted to authenticate on first use
2. Opens browser for OAuth flow
3. Tokens stored securely
4. Automatic token refresh

**Custom Headers:**
```json
{
  "service": {
    "type": "sse",
    "url": "https://mcp.example.com/sse",
    "headers": {
      "Authorization": "Bearer ${API_TOKEN}"
    }
  }
}
```

### Use Cases

**Official Services:**
- GitHub: `https://mcp.github.com/sse`
- Other hosted MCP servers

**Custom Hosted Servers:**
Deploy your own MCP server and expose via HTTPS + SSE.

### Best Practices

1. **Always use HTTPS, never HTTP**
2. **Let OAuth handle authentication when available**
3. **Use environment variables for tokens**
4. **Handle connection failures gracefully**
5. **Document OAuth scopes required**

### Troubleshooting

**Connection refused:**
- Check URL is correct and accessible
- Verify HTTPS certificate is valid
- Check network connectivity
- Review firewall settings

**OAuth fails:**
- Clear cached tokens
- Check OAuth scopes
- Verify redirect URLs
- Re-authenticate

## HTTP (REST API)

### Overview

Connect to RESTful MCP servers via standard HTTP requests. Best for token-based auth and stateless interactions.

### Configuration

**Basic:**
```json
{
  "api": {
    "type": "http",
    "url": "https://api.example.com/mcp"
  }
}
```

**With authentication:**
```json
{
  "api": {
    "type": "http",
    "url": "https://api.example.com/mcp",
    "headers": {
      "Authorization": "Bearer ${API_TOKEN}",
      "Content-Type": "application/json",
      "X-API-Version": "2024-01-01"
    }
  }
}
```

### Request/Response Flow

1. **Tool Discovery**: GET to discover available tools
2. **Tool Invocation**: POST with tool name and parameters
3. **Response**: JSON response with results or errors
4. **Stateless**: Each request independent

### Authentication

**Token-Based:**
```json
{
  "headers": {
    "Authorization": "Bearer ${API_TOKEN}"
  }
}
```

**API Key:**
```json
{
  "headers": {
    "X-API-Key": "${API_KEY}"
  }
}
```

**Custom Auth:**
```json
{
  "headers": {
    "X-Auth-Token": "${AUTH_TOKEN}",
    "X-User-ID": "${USER_ID}"
  }
}
```

### Use Cases

- REST API backends
- Internal services
- Microservices
- Serverless functions

### Best Practices

1. **Use HTTPS for all connections**
2. **Store tokens in environment variables**
3. **Implement retry logic for transient failures**
4. **Handle rate limiting**
5. **Set appropriate timeouts**

### Troubleshooting

**HTTP errors:**
- 401: Check authentication headers
- 403: Verify permissions
- 429: Implement rate limiting
- 500: Check server logs

**Timeout issues:**
- Increase timeout if needed
- Check server performance
- Optimize tool implementations

## WebSocket (Real-time)

### Overview

Connect to MCP servers via WebSocket for real-time bidirectional communication. Best for streaming and low-latency applications.

### Configuration

**Basic:**
```json
{
  "realtime": {
    "type": "ws",
    "url": "wss://mcp.example.com/ws"
  }
}
```

**With authentication:**
```json
{
  "realtime": {
    "type": "ws",
    "url": "wss://mcp.example.com/ws",
    "headers": {
      "Authorization": "Bearer ${TOKEN}",
      "X-Client-ID": "${CLIENT_ID}"
    }
  }
}
```

### Connection Lifecycle

1. **Handshake**: WebSocket upgrade request
2. **Connection**: Persistent bidirectional channel
3. **Messages**: JSON-RPC over WebSocket
4. **Heartbeat**: Keep-alive messages
5. **Reconnection**: Automatic on disconnect

### Use Cases

- Real-time data streaming
- Live updates and notifications
- Collaborative editing
- Low-latency tool calls
- Push notifications from server

### Best Practices

1. **Use WSS (secure WebSocket), never WS**
2. **Implement heartbeat/ping-pong**
3. **Handle reconnection logic**
4. **Buffer messages during disconnection**
5. **Set connection timeouts**

### Troubleshooting

**Connection drops:**
- Implement reconnection logic
- Check network stability
- Verify server supports WebSocket
- Review firewall settings

**Message delivery:**
- Implement message acknowledgment
- Handle out-of-order messages
- Buffer during disconnection

## Comparison Matrix

| Feature | stdio | SSE | HTTP | WebSocket |
|---------|-------|-----|------|-----------|
| **Transport** | Process | HTTP/SSE | HTTP | WebSocket |
| **Direction** | Bidirectional | Server→Client | Request/Response | Bidirectional |
| **State** | Stateful | Stateful | Stateless | Stateful |
| **Auth** | Env vars | OAuth/Headers | Headers | Headers |
| **Use Case** | Local tools | Cloud services | REST APIs | Real-time |
| **Latency** | Lowest | Medium | Medium | Low |
| **Setup** | Easy | Medium | Easy | Medium |
| **Reconnect** | Process respawn | Automatic | N/A | Automatic |

## Choosing the Right Type

**Use stdio when:**
- Running local tools or custom servers
- Need lowest latency
- Working with file systems or local databases
- Distributing server with plugin

**Use SSE when:**
- Connecting to hosted services
- Need OAuth authentication
- Using official MCP servers (Asana, GitHub)
- Want automatic reconnection

**Use HTTP when:**
- Integrating with REST APIs
- Need stateless interactions
- Using token-based auth
- Simple request/response pattern

**Use WebSocket when:**
- Need real-time updates
- Building collaborative features
- Low-latency critical
- Bi-directional streaming required

## Migration Between Types

### From stdio to SSE

**Before (stdio):**
```json
{
  "local-server": {
    "command": "node",
    "args": ["server.js"]
  }
}
```

**After (SSE - deploy server):**
```json
{
  "hosted-server": {
    "type": "sse",
    "url": "https://mcp.example.com/sse"
  }
}
```

### From HTTP to WebSocket

**Before (HTTP):**
```json
{
  "api": {
    "type": "http",
    "url": "https://api.example.com/mcp"
  }
}
```

**After (WebSocket):**
```json
{
  "realtime": {
    "type": "ws",
    "url": "wss://api.example.com/ws"
  }
}
```

Benefits: Real-time updates, lower latency, bi-directional communication.

## Advanced Configuration

### Multiple Servers

Combine different types:

```json
{
  "local-db": {
    "command": "node",
    "args": ["${CLAUDE_PLUGIN_ROOT}/servers/local-db.js", "--db-path", "${CLAUDE_PLUGIN_DATA}/data.db"]
  },
  "cloud-api": {
    "type": "sse",
    "url": "https://mcp.example.com/sse"
  },
  "internal-service": {
    "type": "http",
    "url": "https://api.example.com/mcp",
    "headers": {
      "Authorization": "Bearer ${API_TOKEN}"
    }
  }
}
```

`${CLAUDE_PLUGIN_DATA}` is one folder per plugin, shared by all projects. It survives plugin updates; `${CLAUDE_PLUGIN_ROOT}` does not, so don't store data there.

### Conditional Configuration

Use environment variables to switch servers:

```json
{
  "api": {
    "type": "http",
    "url": "${API_URL}",
    "headers": {
      "Authorization": "Bearer ${API_TOKEN}"
    }
  }
}
```

Set different values for dev/prod:
- Dev: `API_URL=http://localhost:8080/mcp`
- Prod: `API_URL=https://api.example.com/mcp`

## Security Considerations

### Stdio Security

- Validate command paths
- Don't execute user-provided commands
- Limit environment variable access
- Restrict file system access

### Network Security

- Always use HTTPS/WSS
- Validate SSL certificates
- Don't skip certificate verification
- Use secure token storage

### Token Management

- Never hardcode tokens
- Use environment variables
- Rotate tokens regularly
- Implement token refresh
- Document scopes required

## Conclusion

Choose the MCP server type based on your use case:
- **stdio** for local, custom, or NPM-packaged servers
- **SSE** for hosted services with OAuth
- **HTTP** for REST APIs with token auth
- **WebSocket** for real-time bidirectional communication

Test thoroughly and handle errors gracefully for robust MCP integration.
