---
name: plugin-settings
description: This skill should be used when the user asks about "plugin settings", "store plugin configuration", "user-configurable plugin", ".local.md files", "plugin state files", "read YAML frontmatter", "per-project plugin settings", or wants to make plugin behavior configurable. Documents the .claude/plugin-name.local.md pattern for storing plugin-specific configuration with YAML frontmatter and markdown content.
version: 0.1.0
---

# Plugin Settings Pattern for Claude Code Plugins

## Overview

Plugins can store user-configurable settings and state in `.claude/plugin-name.local.md` files within the project directory. This pattern uses YAML frontmatter for structured configuration and markdown content for prompts or additional context.

**Key characteristics:**
- File location: `.claude/plugin-name.local.md` in project root
- Structure: YAML frontmatter + markdown body
- Purpose: Per-project plugin configuration and state
- Usage: Read from hooks, commands, and agents
- Lifecycle: User-managed (not in git, should be in `.gitignore`)

## File Structure

### Basic Template

```markdown
---
enabled: true
setting1: value1
setting2: value2
numeric_setting: 42
list_setting: ["item1", "item2"]
---

# Additional Context

This markdown body can contain:
- Task descriptions
- Additional instructions
- Prompts to feed back to Claude
- Documentation or notes
```

### Example: Plugin State File

**.claude/my-plugin.local.md:**
```markdown
---
enabled: true
strict_mode: false
max_retries: 3
notification_level: info
coordinator_session: team-leader
---

# Plugin Configuration

This plugin is configured for standard validation mode.
Contact @team-lead with questions.
```

## Reading Settings Files

### From Hooks (Bash Scripts)

**Pattern: Check existence and parse frontmatter**

```bash
#!/bin/bash
set -euo pipefail

# Define state file path
STATE_FILE=".claude/my-plugin.local.md"

# Quick exit if file doesn't exist
if [[ ! -f "$STATE_FILE" ]]; then
  exit 0  # Plugin not configured, skip
fi

# Parse YAML frontmatter (between --- markers)
FRONTMATTER=$(sed -n '/^---$/,/^---$/{ /^---$/d; p; }' "$STATE_FILE")

# Extract individual fields
ENABLED=$(echo "$FRONTMATTER" | grep '^enabled:' | sed 's/enabled: *//' | sed 's/^"\(.*\)"$/\1/')
STRICT_MODE=$(echo "$FRONTMATTER" | grep '^strict_mode:' | sed 's/strict_mode: *//' | sed 's/^"\(.*\)"$/\1/')

# Check if enabled
if [[ "$ENABLED" != "true" ]]; then
  exit 0  # Disabled
fi

# Use configuration in hook logic
if [[ "$STRICT_MODE" == "true" ]]; then
  # Apply strict validation
  # ...
fi
```

See `examples/read-settings-hook.sh` for complete working example.

### From Commands

Commands can read settings files to customize behavior:

```markdown
---
description: Process data with plugin
allowed-tools: ["Read", "Bash"]
---

# Process Command

Steps:
1. Check if settings exist at `.claude/my-plugin.local.md`
2. Read configuration using Read tool
3. Parse YAML frontmatter to extract settings
4. Apply settings to processing logic
5. Execute with configured behavior
```

### From Agents

Agents can reference settings in their instructions:

```markdown
---
name: configured-agent
description: Agent that adapts to project settings
---

Check for plugin settings at `.claude/my-plugin.local.md`.
If present, parse YAML frontmatter and adapt behavior according to:
- enabled: Whether plugin is active
- mode: Processing mode (strict, standard, lenient)
- Additional configuration fields
```

## Parsing Techniques

### Extract Frontmatter

```bash
# Extract everything between --- markers
FRONTMATTER=$(sed -n '/^---$/,/^---$/{ /^---$/d; p; }' "$FILE")
```

### Read Individual Fields

**String fields:**
```bash
VALUE=$(echo "$FRONTMATTER" | grep '^field_name:' | sed 's/field_name: *//' | sed 's/^"\(.*\)"$/\1/')
```

**Boolean fields:**
```bash
ENABLED=$(echo "$FRONTMATTER" | grep '^enabled:' | sed 's/enabled: *//')
# Compare: if [[ "$ENABLED" == "true" ]]; then
```

**Numeric fields:**
```bash
MAX=$(echo "$FRONTMATTER" | grep '^max_value:' | sed 's/max_value: *//')
# Use: if [[ $MAX -gt 100 ]]; then
```

### Read Markdown Body

Extract content after second `---`:

```bash
# Get everything after closing ---
BODY=$(awk '/^---$/{i++; next} i>=2' "$FILE")
```

## Common Patterns

### Pattern 1: Temporarily Active Hooks

Use settings file to control hook activation:

```bash
#!/bin/bash
STATE_FILE=".claude/security-scan.local.md"

# Quick exit if not configured
if [[ ! -f "$STATE_FILE" ]]; then
  exit 0
fi

# Read enabled flag
FRONTMATTER=$(sed -n '/^---$/,/^---$/{ /^---$/d; p; }' "$STATE_FILE")
ENABLED=$(echo "$FRONTMATTER" | grep '^enabled:' | sed 's/enabled: *//')

if [[ "$ENABLED" != "true" ]]; then
  exit 0  # Disabled
fi

# Run hook logic
# ...
```

**Use case:** Enable/disable hooks without editing hooks.json (requires restart).

### Pattern 2: Agent State Management

Store agent-specific state and configuration:

**.claude/multi-agent-swarm.local.md:**
```markdown
---
agent_name: auth-agent
task_number: 3.5
pr_number: 1234
coordinator_session: team-leader
enabled: true
dependencies: ["Task 3.4"]
---

# Task Assignment

Implement JWT authentication for the API.

**Success Criteria:**
- Authentication endpoints created
- Tests passing
- PR created and CI green
```

Read from hooks to coordinate agents:

```bash
AGENT_NAME=$(echo "$FRONTMATTER" | grep '^agent_name:' | sed 's/agent_name: *//')
COORDINATOR=$(echo "$FRONTMATTER" | grep '^coordinator_session:' | sed 's/coordinator_session: *//')

# Send notification to coordinator
tmux send-keys -t "$COORDINATOR" "Agent $AGENT_NAME completed task" Enter
```

### Pattern 3: Configuration-Driven Behavior

**.claude/my-plugin.local.md:**
```markdown
---
validation_level: strict
max_file_size: 1000000
allowed_extensions: [".js", ".ts", ".tsx"]
enable_logging: true
---

# Validation Configuration

Strict mode enabled for this project.
All writes validated against security policies.
```

Use in hooks or commands:

```bash
LEVEL=$(echo "$FRONTMATTER" | grep '^validation_level:' | sed 's/validation_level: *//')

case "$LEVEL" in
  strict)
    # Apply strict validation
    ;;
  standard)
    # Apply standard validation
    ;;
  lenient)
    # Apply lenient validation
    ;;
esac
```

## Creating Settings Files

### From Commands

Commands can create settings files:

```markdown
# Setup Command

Steps:
1. Ask user for configuration preferences
2. Create `.claude/my-plugin.local.md` with YAML frontmatter
3. Set appropriate values based on user input
4. Inform user that settings are saved
5. Remind user to restart Claude Code for hooks to recognize changes
```

### Template Generation

Provide template in plugin README:

```markdown
## Configuration

Create `.claude/my-plugin.local.md` in your project:

\`\`\`markdown
---
enabled: true
mode: standard
max_retries: 3
---

# Plugin Configuration

Your settings are active.
\`\`\`

After creating or editing, restart Claude Code for changes to take effect.
```

## Best Practices

### File Naming

✅ **DO:**
- Use `.claude/plugin-name.local.md` format
- Match plugin name exactly
- Use `.local.md` suffix for user-local files

❌ **DON'T:**
- Use different directory (not `.claude/`)
- Use inconsistent naming
- Use `.md` without `.local` (might be committed)

### Gitignore

Always add to `.gitignore`:

```gitignore
.claude/*.local.md
.claude/*.local.json
```

Document this in plugin README.

### Defaults

Provide sensible defaults when settings file doesn't exist:

```bash
if [[ ! -f "$STATE_FILE" ]]; then
  # Use defaults
  ENABLED=true
  MODE=standard
else
  # Read from file
  # ...
fi
```

### Validation

Validate settings values:

```bash
MAX=$(echo "$FRONTMATTER" | grep '^max_value:' | sed 's/max_value: *//')

# Validate numeric range
if ! [[ "$MAX" =~ ^[0-9]+$ ]] || [[ $MAX -lt 1 ]] || [[ $MAX -gt 100 ]]; then
  echo "⚠️  Invalid max_value in settings (must be 1-100)" >&2
  MAX=10  # Use default
fi
```

### Restart Requirement

**Important:** Settings changes require Claude Code restart.

Document in your README:

```markdown
## Changing Settings

After editing `.claude/my-plugin.local.md`:
1. Save the file
2. Exit Claude Code
3. Restart: `claude` or `cc`
4. New settings will be loaded
```

Hooks cannot be hot-swapped within a session.

## Security Considerations

### Sanitize User Input

When writing settings files from user input:

```bash
# Escape quotes in user input
SAFE_VALUE=$(echo "$USER_INPUT" | sed 's/"/\\"/g')

# Write to file
cat > "$STATE_FILE" <<EOF
---
user_setting: "$SAFE_VALUE"
---
EOF
```

### Validate File Paths

If settings contain file paths:

```bash
FILE_PATH=$(echo "$FRONTMATTER" | grep '^data_file:' | sed 's/data_file: *//')

# Check for path traversal
if [[ "$FILE_PATH" == *".."* ]]; then
  echo "⚠️  Invalid path in settings (path traversal)" >&2
  exit 2
fi
```

### Permissions

Settings files should be:
- Readable by user only (`chmod 600`)
- Not committed to git
- Not shared between users

## Real-World Examples

### multi-agent-swarm Plugin

**.claude/multi-agent-swarm.local.md:**
```markdown
---
agent_name: auth-implementation
task_number: 3.5
pr_number: 1234
coordinator_session: team-leader
enabled: true
dependencies: ["Task 3.4"]
additional_instructions: Use JWT tokens, not sessions
---

# Task: Implement Authentication

Build JWT-based authentication for the REST API.
Coordinate with auth-agent on shared types.
```

**Hook usage (agent-stop-notification.sh):**
- Checks if file exists (line 15-18: quick exit if not)
- Parses frontmatter to get coordinator_session, agent_name, enabled
- Sends notifications to coordinator if enabled
- Allows quick activation/deactivation via `enabled: true/false`

### ralph-loop Plugin

**.claude/ralph-loop.local.md:**
```markdown
---
iteration: 1
max_iterations: 10
completion_promise: "All tests passing and build successful"
---

Fix all the linting errors in the project.
Make sure tests pass after each fix.
```

**Hook usage (stop-hook.sh):**
- Checks if file exists (line 15-18: quick exit if not active)
- Reads iteration count and max_iterations
- Extracts completion_promise for loop termination
- Reads body as the prompt to feed back
- Updates iteration count on each loop

## Quick Reference

### File Location

```
project-root/
└── .claude/
    └── plugin-name.local.md
```

### Frontmatter Parsing

```bash
# Extract frontmatter
FRONTMATTER=$(sed -n '/^---$/,/^---$/{ /^---$/d; p; }' "$FILE")

# Read field
VALUE=$(echo "$FRONTMATTER" | grep '^field:' | sed 's/field: *//' | sed 's/^"\(.*\)"$/\1/')
```

### Body Parsing

```bash
# Extract body (after second ---)
BODY=$(awk '/^---$/{i++; next} i>=2' "$FILE")
```

### Quick Exit Pattern

```bash
if [[ ! -f ".claude/my-plugin.local.md" ]]; then
  exit 0  # Not configured
fi
```

## Additional Resources

### Reference Files

For detailed implementation patterns:

- **`references/parsing-techniques.md`** - Complete guide to parsing YAML frontmatter and markdown bodies
- **`references/real-world-examples.md`** - Deep dive into multi-agent-swarm and ralph-loop implementations

### Example Files

Working examples in `examples/`:

- **`read-settings-hook.sh`** - Hook that reads and uses settings
- **`create-settings-command.md`** - Command that creates settings file
- **`example-settings.md`** - Template settings file

### Utility Scripts

Development tools in `scripts/`:

- **`validate-settings.sh`** - Validate settings file structure
- **`parse-frontmatter.sh`** - Extract frontmatter fields

## Implementation Workflow

To add settings to a plugin:

1. Design settings schema (which fields, types, defaults)
2. Create template file in plugin documentation
3. Add gitignore entry for `.claude/*.local.md`
4. Implement settings parsing in hooks/commands
5. Use quick-exit pattern (check file exists, check enabled field)
6. Document settings in plugin README with template
7. Remind users that changes require Claude Code restart

Focus on keeping settings simple and providing good defaults when settings file doesn't exist.
