# Real-World Plugin Settings Examples

Detailed analysis of how production plugins use the `.claude/plugin-name.local.md` pattern.

## multi-agent-swarm Plugin

### Settings File Structure

**.claude/multi-agent-swarm.local.md:**

```markdown
---
agent_name: auth-implementation
task_number: 3.5
pr_number: 1234
coordinator_session: team-leader
enabled: true
dependencies: ["Task 3.4"]
additional_instructions: "Use JWT tokens, not sessions"
---

# Task: Implement Authentication

Build JWT-based authentication for the REST API.

## Requirements
- JWT token generation and validation
- Refresh token flow
- Secure password hashing

## Success Criteria
- Auth endpoints implemented
- Tests passing (100% coverage)
- PR created and CI green
- Documentation updated

## Coordination
Depends on Task 3.4 (user model).
Report status to 'team-leader' session.
```

### How It's Used

**File:** `hooks/agent-stop-notification.sh`

**Purpose:** Send notifications to coordinator when agent becomes idle

**Implementation:**

```bash
#!/bin/bash
set -euo pipefail

SWARM_STATE_FILE=".claude/multi-agent-swarm.local.md"

# Quick exit if no swarm active
if [[ ! -f "$SWARM_STATE_FILE" ]]; then
  exit 0
fi

# Parse frontmatter
FRONTMATTER=$(sed -n '/^---$/,/^---$/{ /^---$/d; p; }' "$SWARM_STATE_FILE")

# Extract configuration
COORDINATOR_SESSION=$(echo "$FRONTMATTER" | grep '^coordinator_session:' | sed 's/coordinator_session: *//' | sed 's/^"\(.*\)"$/\1/')
AGENT_NAME=$(echo "$FRONTMATTER" | grep '^agent_name:' | sed 's/agent_name: *//' | sed 's/^"\(.*\)"$/\1/')
TASK_NUMBER=$(echo "$FRONTMATTER" | grep '^task_number:' | sed 's/task_number: *//' | sed 's/^"\(.*\)"$/\1/')
PR_NUMBER=$(echo "$FRONTMATTER" | grep '^pr_number:' | sed 's/pr_number: *//' | sed 's/^"\(.*\)"$/\1/')
ENABLED=$(echo "$FRONTMATTER" | grep '^enabled:' | sed 's/enabled: *//')

# Check if enabled
if [[ "$ENABLED" != "true" ]]; then
  exit 0
fi

# Send notification to coordinator
NOTIFICATION="🤖 Agent ${AGENT_NAME} (Task ${TASK_NUMBER}, PR #${PR_NUMBER}) is idle."

if tmux has-session -t "$COORDINATOR_SESSION" 2>/dev/null; then
  tmux send-keys -t "$COORDINATOR_SESSION" "$NOTIFICATION" Enter
  sleep 0.5
  tmux send-keys -t "$COORDINATOR_SESSION" Enter
fi

exit 0
```

**Key patterns:**
1. **Quick exit** (line 7-9): Returns immediately if file doesn't exist
2. **Field extraction** (lines 11-17): Parses each frontmatter field
3. **Enabled check** (lines 19-21): Respects enabled flag
4. **Action based on settings** (lines 23-29): Uses coordinator_session to send notification

### Creation

**File:** `commands/launch-swarm.md`

Settings files are created during swarm launch with:

```bash
cat > "$WORKTREE_PATH/.claude/multi-agent-swarm.local.md" <<EOF
---
agent_name: $AGENT_NAME
task_number: $TASK_ID
pr_number: TBD
coordinator_session: $COORDINATOR_SESSION
enabled: true
dependencies: [$DEPENDENCIES]
additional_instructions: "$EXTRA_INSTRUCTIONS"
---

# Task: $TASK_DESCRIPTION

$TASK_DETAILS
EOF
```

### Updates

PR number updated after PR creation:

```bash
# Update pr_number field
sed "s/^pr_number: .*/pr_number: $PR_NUM/" \
  ".claude/multi-agent-swarm.local.md" > temp.md
mv temp.md ".claude/multi-agent-swarm.local.md"
```

## ralph-loop Plugin

### Settings File Structure

**.claude/ralph-loop.local.md:**

```markdown
---
iteration: 1
max_iterations: 10
completion_promise: "All tests passing and build successful"
started_at: "2025-01-15T14:30:00Z"
---

Fix all the linting errors in the project.
Make sure tests pass after each fix.
Document any changes needed in CLAUDE.md.
```

### How It's Used

**File:** `hooks/stop-hook.sh`

**Purpose:** Prevent session exit and loop Claude's output back as input

**Implementation:**

```bash
#!/bin/bash
set -euo pipefail

RALPH_STATE_FILE=".claude/ralph-loop.local.md"

# Quick exit if no active loop
if [[ ! -f "$RALPH_STATE_FILE" ]]; then
  exit 0
fi

# Parse frontmatter
FRONTMATTER=$(sed -n '/^---$/,/^---$/{ /^---$/d; p; }' "$RALPH_STATE_FILE")

# Extract configuration
ITERATION=$(echo "$FRONTMATTER" | grep '^iteration:' | sed 's/iteration: *//')
MAX_ITERATIONS=$(echo "$FRONTMATTER" | grep '^max_iterations:' | sed 's/max_iterations: *//')
COMPLETION_PROMISE=$(echo "$FRONTMATTER" | grep '^completion_promise:' | sed 's/completion_promise: *//' | sed 's/^"\(.*\)"$/\1/')

# Check max iterations
if [[ $MAX_ITERATIONS -gt 0 ]] && [[ $ITERATION -ge $MAX_ITERATIONS ]]; then
  echo "🛑 Ralph loop: Max iterations ($MAX_ITERATIONS) reached."
  rm "$RALPH_STATE_FILE"
  exit 0
fi

# Get transcript and check for completion promise
TRANSCRIPT_PATH=$(echo "$HOOK_INPUT" | jq -r '.transcript_path')
LAST_OUTPUT=$(grep '"role":"assistant"' "$TRANSCRIPT_PATH" | tail -1 | jq -r '.message.content | map(select(.type == "text")) | map(.text) | join("\n")')

# Check for completion
if [[ "$COMPLETION_PROMISE" != "null" ]] && [[ -n "$COMPLETION_PROMISE" ]]; then
  PROMISE_TEXT=$(echo "$LAST_OUTPUT" | perl -0777 -pe 's/.*?<promise>(.*?)<\/promise>.*/$1/s; s/^\s+|\s+$//g')

  if [[ "$PROMISE_TEXT" = "$COMPLETION_PROMISE" ]]; then
    echo "✅ Ralph loop: Detected completion"
    rm "$RALPH_STATE_FILE"
    exit 0
  fi
fi

# Continue loop - increment iteration
NEXT_ITERATION=$((ITERATION + 1))

# Extract prompt from markdown body
PROMPT_TEXT=$(awk '/^---$/{i++; next} i>=2' "$RALPH_STATE_FILE")

# Update iteration counter
TEMP_FILE="${RALPH_STATE_FILE}.tmp.$$"
sed "s/^iteration: .*/iteration: $NEXT_ITERATION/" "$RALPH_STATE_FILE" > "$TEMP_FILE"
mv "$TEMP_FILE" "$RALPH_STATE_FILE"

# Block exit and feed prompt back
jq -n \
  --arg prompt "$PROMPT_TEXT" \
  --arg msg "🔄 Ralph iteration $NEXT_ITERATION" \
  '{
    "decision": "block",
    "reason": $prompt,
    "systemMessage": $msg
  }'

exit 0
```

**Key patterns:**
1. **Quick exit** (line 7-9): Skip if not active
2. **Iteration tracking** (lines 11-20): Count and enforce max iterations
3. **Promise detection** (lines 25-33): Check for completion signal in output
4. **Prompt extraction** (line 38): Read markdown body as next prompt
5. **State update** (lines 40-43): Increment iteration atomically
6. **Loop continuation** (lines 45-53): Block exit and feed prompt back

### Creation

**File:** `scripts/setup-ralph-loop.sh`

```bash
#!/bin/bash
PROMPT="$1"
MAX_ITERATIONS="${2:-0}"
COMPLETION_PROMISE="${3:-}"

# Create state file
cat > ".claude/ralph-loop.local.md" <<EOF
---
iteration: 1
max_iterations: $MAX_ITERATIONS
completion_promise: "$COMPLETION_PROMISE"
started_at: "$(date -Iseconds)"
---

$PROMPT
EOF

echo "Ralph loop initialized: .claude/ralph-loop.local.md"
```

## Pattern Comparison

| Feature | multi-agent-swarm | ralph-loop |
|---------|-------------------|--------------|
| **File** | `.claude/multi-agent-swarm.local.md` | `.claude/ralph-loop.local.md` |
| **Purpose** | Agent coordination state | Loop iteration state |
| **Frontmatter** | Agent metadata | Loop configuration |
| **Body** | Task assignment | Prompt to loop |
| **Updates** | PR number, status | Iteration counter |
| **Deletion** | Manual or on completion | On loop exit |
| **Hook** | Stop (notifications) | Stop (loop control) |

## Best Practices from Real Plugins

### 1. Quick Exit Pattern

Both plugins check file existence first:

```bash
if [[ ! -f "$STATE_FILE" ]]; then
  exit 0  # Not active
fi
```

**Why:** Avoids errors when plugin isn't configured and performs fast.

### 2. Enabled Flag

Both use an `enabled` field for explicit control:

```yaml
enabled: true
```

**Why:** Allows temporary deactivation without deleting file.

### 3. Atomic Updates

Both use temp file + atomic move:

```bash
TEMP_FILE="${FILE}.tmp.$$"
sed "s/^field: .*/field: $NEW_VALUE/" "$FILE" > "$TEMP_FILE"
mv "$TEMP_FILE" "$FILE"
```

**Why:** Prevents corruption if process is interrupted.

### 4. Quote Handling

Both strip surrounding quotes from YAML values:

```bash
sed 's/^"\(.*\)"$/\1/'
```

**Why:** YAML allows both `field: value` and `field: "value"`.

### 5. Error Handling

Both handle missing/corrupt files gracefully:

```bash
if [[ ! -f "$FILE" ]]; then
  exit 0  # No error, just not configured
fi

if [[ -z "$CRITICAL_FIELD" ]]; then
  echo "Settings file corrupt" >&2
  rm "$FILE"  # Clean up
  exit 0
fi
```

**Why:** Fails gracefully instead of crashing.

## Anti-Patterns to Avoid

### ❌ Hardcoded Paths

```bash
# BAD
FILE="/Users/alice/.claude/my-plugin.local.md"

# GOOD
FILE=".claude/my-plugin.local.md"
```

### ❌ Unquoted Variables

```bash
# BAD
echo $VALUE

# GOOD
echo "$VALUE"
```

### ❌ Non-Atomic Updates

```bash
# BAD: Can corrupt file if interrupted
sed -i "s/field: .*/field: $VALUE/" "$FILE"

# GOOD: Atomic
TEMP_FILE="${FILE}.tmp.$$"
sed "s/field: .*/field: $VALUE/" "$FILE" > "$TEMP_FILE"
mv "$TEMP_FILE" "$FILE"
```

### ❌ No Default Values

```bash
# BAD: Fails if field missing
if [[ $MAX -gt 100 ]]; then
  # MAX might be empty!
fi

# GOOD: Provide default
MAX=${MAX:-10}
```

### ❌ Ignoring Edge Cases

```bash
# BAD: Assumes exactly 2 --- markers
sed -n '/^---$/,/^---$/{ /^---$/d; p; }'

# GOOD: Handles --- in body
awk '/^---$/{i++; next} i>=2'  # For body
```

## Conclusion

The `.claude/plugin-name.local.md` pattern provides:
- Simple, human-readable configuration
- Version-control friendly (gitignored)
- Per-project settings
- Easy parsing with standard bash tools
- Supports both structured config (YAML) and freeform content (markdown)

Use this pattern for any plugin that needs user-configurable behavior or state persistence.
