---
name: skill-development
description: This skill should be used when the user wants to "create a skill", "add a skill to plugin", "write a new skill", "improve skill description", "organize skill content", or needs guidance on skill structure, progressive disclosure, or skill development best practices for Claude Code plugins.
version: 0.1.0
---

# Skill Development for Claude Code Plugins

This skill provides guidance for creating effective skills for Claude Code plugins.

## About Skills

Skills are modular, self-contained packages that extend Claude's capabilities by providing
specialized knowledge, workflows, and tools. Think of them as "onboarding guides" for specific
domains or tasks—they transform Claude from a general-purpose agent into a specialized agent
equipped with procedural knowledge that no model can fully possess.

### What Skills Provide

1. Specialized workflows - Multi-step procedures for specific domains
2. Tool integrations - Instructions for working with specific file formats or APIs
3. Domain expertise - Company-specific knowledge, schemas, business logic
4. Bundled resources - Scripts, references, and assets for complex and repetitive tasks

### Anatomy of a Skill

Every skill consists of a required SKILL.md file and optional bundled resources:

```
skill-name/
├── SKILL.md (required)
│   ├── YAML frontmatter metadata (required)
│   │   ├── name: (required)
│   │   └── description: (required)
│   └── Markdown instructions (required)
└── Bundled Resources (optional)
    ├── scripts/          - Executable code (Python/Bash/etc.)
    ├── references/       - Documentation intended to be loaded into context as needed
    └── assets/           - Files used in output (templates, icons, fonts, etc.)
```

#### SKILL.md (required)

**Metadata Quality:** The `name` and `description` in YAML frontmatter determine when Claude will use the skill. Be specific about what the skill does and when to use it. Use the third-person (e.g. "This skill should be used when..." instead of "Use this skill when...").

#### Bundled Resources (optional)

##### Scripts (`scripts/`)

Executable code (Python/Bash/etc.) for tasks that require deterministic reliability or are repeatedly rewritten.

- **When to include**: When the same code is being rewritten repeatedly or deterministic reliability is needed
- **Example**: `scripts/rotate_pdf.py` for PDF rotation tasks
- **Benefits**: Token efficient, deterministic, may be executed without loading into context
- **Note**: Scripts may still need to be read by Claude for patching or environment-specific adjustments

##### References (`references/`)

Documentation and reference material intended to be loaded as needed into context to inform Claude's process and thinking.

- **When to include**: For documentation that Claude should reference while working
- **Examples**: `references/finance.md` for financial schemas, `references/mnda.md` for company NDA template, `references/policies.md` for company policies, `references/api_docs.md` for API specifications
- **Use cases**: Database schemas, API documentation, domain knowledge, company policies, detailed workflow guides
- **Benefits**: Keeps SKILL.md lean, loaded only when Claude determines it's needed
- **Best practice**: If files are large (>10k words), include grep search patterns in SKILL.md
- **Avoid duplication**: Information should live in either SKILL.md or references files, not both. Prefer references files for detailed information unless it's truly core to the skill—this keeps SKILL.md lean while making information discoverable without hogging the context window. Keep only essential procedural instructions and workflow guidance in SKILL.md; move detailed reference material, schemas, and examples to references files.

##### Assets (`assets/`)

Files not intended to be loaded into context, but rather used within the output Claude produces.

- **When to include**: When the skill needs files that will be used in the final output
- **Examples**: `assets/logo.png` for brand assets, `assets/slides.pptx` for PowerPoint templates, `assets/frontend-template/` for HTML/React boilerplate, `assets/font.ttf` for typography
- **Use cases**: Templates, images, icons, boilerplate code, fonts, sample documents that get copied or modified
- **Benefits**: Separates output resources from documentation, enables Claude to use files without loading them into context

### Progressive Disclosure Design Principle

Skills use a three-level loading system to manage context efficiently:

1. **Metadata (name + description)** - Always in context (~100 words)
2. **SKILL.md body** - When skill triggers (<5k words)
3. **Bundled resources** - As needed by Claude (Unlimited*)

*Unlimited because scripts can be executed without reading into context window.

## Skill Creation Process

To create a skill, follow the "Skill Creation Process" in order, skipping steps only if there is a clear reason why they are not applicable.

### Step 1: Understanding the Skill with Concrete Examples

Skip this step only when the skill's usage patterns are already clearly understood. It remains valuable even when working with an existing skill.

To create an effective skill, clearly understand concrete examples of how the skill will be used. This understanding can come from either direct user examples or generated examples that are validated with user feedback.

For example, when building an image-editor skill, relevant questions include:

- "What functionality should the image-editor skill support? Editing, rotating, anything else?"
- "Can you give some examples of how this skill would be used?"
- "I can imagine users asking for things like 'Remove the red-eye from this image' or 'Rotate this image'. Are there other ways you imagine this skill being used?"
- "What would a user say that should trigger this skill?"

To avoid overwhelming users, avoid asking too many questions in a single message. Start with the most important questions and follow up as needed for better effectiveness.

Conclude this step when there is a clear sense of the functionality the skill should support.

### Step 2: Planning the Reusable Skill Contents

To turn concrete examples into an effective skill, analyze each example by:

1. Considering how to execute on the example from scratch
2. Identifying what scripts, references, and assets would be helpful when executing these workflows repeatedly

Example: When building a `pdf-editor` skill to handle queries like "Help me rotate this PDF," the analysis shows:

1. Rotating a PDF requires re-writing the same code each time
2. A `scripts/rotate_pdf.py` script would be helpful to store in the skill

Example: When designing a `frontend-webapp-builder` skill for queries like "Build me a todo app" or "Build me a dashboard to track my steps," the analysis shows:

1. Writing a frontend webapp requires the same boilerplate HTML/React each time
2. An `assets/hello-world/` template containing the boilerplate HTML/React project files would be helpful to store in the skill

Example: When building a `big-query` skill to handle queries like "How many users have logged in today?" the analysis shows:

1. Querying BigQuery requires re-discovering the table schemas and relationships each time
2. A `references/schema.md` file documenting the table schemas would be helpful to store in the skill

**For Claude Code plugins:** When building a hooks skill, the analysis shows:
1. Developers repeatedly need to validate hooks.json and test hook scripts
2. `scripts/validate-hook-schema.sh` and `scripts/test-hook.sh` utilities would be helpful
3. `references/patterns.md` for detailed hook patterns to avoid bloating SKILL.md

To establish the skill's contents, analyze each concrete example to create a list of the reusable resources to include: scripts, references, and assets.

### Step 3: Create Skill Structure

For Claude Code plugins, create the skill directory structure:

```bash
mkdir -p plugin-name/skills/skill-name/{references,examples,scripts}
touch plugin-name/skills/skill-name/SKILL.md
```

**Note:** Unlike the generic skill-creator which uses `init_skill.py`, plugin skills are created directly in the plugin's `skills/` directory with a simpler manual structure.

### Step 4: Edit the Skill

When editing the (newly-created or existing) skill, remember that the skill is being created for another instance of Claude to use. Focus on including information that would be beneficial and non-obvious to Claude. Consider what procedural knowledge, domain-specific details, or reusable assets would help another Claude instance execute these tasks more effectively.

#### Start with Reusable Skill Contents

To begin implementation, start with the reusable resources identified above: `scripts/`, `references/`, and `assets/` files. Note that this step may require user input. For example, when implementing a `brand-guidelines` skill, the user may need to provide brand assets or templates to store in `assets/`, or documentation to store in `references/`.

Also, delete any example files and directories not needed for the skill. Create only the directories you actually need (references/, examples/, scripts/).

#### Update SKILL.md

**Writing Style:** Write the entire skill using **imperative/infinitive form** (verb-first instructions), not second person. Use objective, instructional language (e.g., "To accomplish X, do Y" rather than "You should do X" or "If you need to do X"). This maintains consistency and clarity for AI consumption.

**Description (Frontmatter):** Use third-person format with specific trigger phrases:

```yaml
---
name: Skill Name
description: This skill should be used when the user asks to "specific phrase 1", "specific phrase 2", "specific phrase 3". Include exact phrases users would say that should trigger this skill. Be concrete and specific.
version: 0.1.0
---
```

**Good description examples:**
```yaml
description: This skill should be used when the user asks to "create a hook", "add a PreToolUse hook", "validate tool use", "implement prompt-based hooks", or mentions hook events (PreToolUse, PostToolUse, Stop).
```

**Bad description examples:**
```yaml
description: Use this skill when working with hooks.  # Wrong person, vague
description: Load when user needs hook help.  # Not third person
description: Provides hook guidance.  # No trigger phrases
```

To complete SKILL.md body, answer the following questions:

1. What is the purpose of the skill, in a few sentences?
2. When should the skill be used? (Include this in frontmatter description with specific triggers)
3. In practice, how should Claude use the skill? All reusable skill contents developed above should be referenced so that Claude knows how to use them.

**Keep SKILL.md lean:** Target 1,500-2,000 words for the body. Move detailed content to references/:
- Detailed patterns → `references/patterns.md`
- Advanced techniques → `references/advanced.md`
- Migration guides → `references/migration.md`
- API references → `references/api-reference.md`

**Reference resources in SKILL.md:**
```markdown
## Additional Resources

### Reference Files

For detailed patterns and techniques, consult:
- **`references/patterns.md`** - Common patterns
- **`references/advanced.md`** - Advanced use cases

### Example Files

Working examples in `examples/`:
- **`example-script.sh`** - Working example
```

### Step 5: Validate and Test

**For plugin skills, validation is different from generic skills:**

1. **Check structure**: Skill directory in `plugin-name/skills/skill-name/`
2. **Validate SKILL.md**: Has frontmatter with name and description
3. **Check trigger phrases**: Description includes specific user queries
4. **Verify writing style**: Body uses imperative/infinitive form, not second person
5. **Test progressive disclosure**: SKILL.md is lean (~1,500-2,000 words), detailed content in references/
6. **Check references**: All referenced files exist
7. **Validate examples**: Examples are complete and correct
8. **Test scripts**: Scripts are executable and work correctly

**Use the skill-reviewer agent:**
```
Ask: "Review my skill and check if it follows best practices"
```

The skill-reviewer agent will check description quality, content organization, and progressive disclosure.

### Step 6: Iterate

After testing the skill, users may request improvements. Often this happens right after using the skill, with fresh context of how the skill performed.

**Iteration workflow:**
1. Use the skill on real tasks
2. Notice struggles or inefficiencies
3. Identify how SKILL.md or bundled resources should be updated
4. Implement changes and test again

**Common improvements:**
- Strengthen trigger phrases in description
- Move long sections from SKILL.md to references/
- Add missing examples or scripts
- Clarify ambiguous instructions
- Add edge case handling

## Plugin-Specific Considerations

### Skill Location in Plugins

Plugin skills live in the plugin's `skills/` directory:

```
my-plugin/
├── .claude-plugin/
│   └── plugin.json
├── commands/
├── agents/
└── skills/
    └── my-skill/
        ├── SKILL.md
        ├── references/
        ├── examples/
        └── scripts/
```

### Auto-Discovery

Claude Code automatically discovers skills:
- Scans `skills/` directory
- Finds subdirectories containing `SKILL.md`
- Loads skill metadata (name + description) always
- Loads SKILL.md body when skill triggers
- Loads references/examples when needed

### No Packaging Needed

Plugin skills are distributed as part of the plugin, not as separate ZIP files. Users get skills when they install the plugin.

### Testing in Plugins

Test skills by installing plugin locally:

```bash
# Test with --plugin-dir
cc --plugin-dir /path/to/plugin

# Ask questions that should trigger the skill
# Verify skill loads correctly
```

## Examples from Plugin-Dev

Study the skills in this plugin as examples of best practices:

**hook-development skill:**
- Excellent trigger phrases: "create a hook", "add a PreToolUse hook", etc.
- Lean SKILL.md (1,651 words)
- 3 references/ files for detailed content
- 3 examples/ of working hooks
- 3 scripts/ utilities

**agent-development skill:**
- Strong triggers: "create an agent", "agent frontmatter", etc.
- Focused SKILL.md (1,438 words)
- References include the AI generation prompt from Claude Code
- Complete agent examples

**plugin-settings skill:**
- Specific triggers: "plugin settings", ".local.md files", "YAML frontmatter"
- References show real implementations (multi-agent-swarm, ralph-loop)
- Working parsing scripts

Each demonstrates progressive disclosure and strong triggering.

## Progressive Disclosure in Practice

### What Goes in SKILL.md

**Include (always loaded when skill triggers):**
- Core concepts and overview
- Essential procedures and workflows
- Quick reference tables
- Pointers to references/examples/scripts
- Most common use cases

**Keep under 3,000 words, ideally 1,500-2,000 words**

### What Goes in references/

**Move to references/ (loaded as needed):**
- Detailed patterns and advanced techniques
- Comprehensive API documentation
- Migration guides
- Edge cases and troubleshooting
- Extensive examples and walkthroughs

**Each reference file can be large (2,000-5,000+ words)**

### What Goes in examples/

**Working code examples:**
- Complete, runnable scripts
- Configuration files
- Template files
- Real-world usage examples

**Users can copy and adapt these directly**

### What Goes in scripts/

**Utility scripts:**
- Validation tools
- Testing helpers
- Parsing utilities
- Automation scripts

**Should be executable and documented**

## Writing Style Requirements

### Imperative/Infinitive Form

Write using verb-first instructions, not second person:

**Correct (imperative):**
```
To create a hook, define the event type.
Configure the MCP server with authentication.
Validate settings before use.
```

**Incorrect (second person):**
```
You should create a hook by defining the event type.
You need to configure the MCP server.
You must validate settings before use.
```

### Third-Person in Description

The frontmatter description must use third person:

**Correct:**
```yaml
description: This skill should be used when the user asks to "create X", "configure Y"...
```

**Incorrect:**
```yaml
description: Use this skill when you want to create X...
description: Load this skill when user asks...
```

### Objective, Instructional Language

Focus on what to do, not who should do it:

**Correct:**
```
Parse the frontmatter using sed.
Extract fields with grep.
Validate values before use.
```

**Incorrect:**
```
You can parse the frontmatter...
Claude should extract fields...
The user might validate values...
```

## Validation Checklist

Before finalizing a skill:

**Structure:**
- [ ] SKILL.md file exists with valid YAML frontmatter
- [ ] Frontmatter has `name` and `description` fields
- [ ] Markdown body is present and substantial
- [ ] Referenced files actually exist

**Description Quality:**
- [ ] Uses third person ("This skill should be used when...")
- [ ] Includes specific trigger phrases users would say
- [ ] Lists concrete scenarios ("create X", "configure Y")
- [ ] Not vague or generic

**Content Quality:**
- [ ] SKILL.md body uses imperative/infinitive form
- [ ] Body is focused and lean (1,500-2,000 words ideal, <5k max)
- [ ] Detailed content moved to references/
- [ ] Examples are complete and working
- [ ] Scripts are executable and documented

**Progressive Disclosure:**
- [ ] Core concepts in SKILL.md
- [ ] Detailed docs in references/
- [ ] Working code in examples/
- [ ] Utilities in scripts/
- [ ] SKILL.md references these resources

**Testing:**
- [ ] Skill triggers on expected user queries
- [ ] Content is helpful for intended tasks
- [ ] No duplicated information across files
- [ ] References load when needed

## Common Mistakes to Avoid

### Mistake 1: Weak Trigger Description

❌ **Bad:**
```yaml
description: Provides guidance for working with hooks.
```

**Why bad:** Vague, no specific trigger phrases, not third person

✅ **Good:**
```yaml
description: This skill should be used when the user asks to "create a hook", "add a PreToolUse hook", "validate tool use", or mentions hook events. Provides comprehensive hooks API guidance.
```

**Why good:** Third person, specific phrases, concrete scenarios

### Mistake 2: Too Much in SKILL.md

❌ **Bad:**
```
skill-name/
└── SKILL.md  (8,000 words - everything in one file)
```

**Why bad:** Bloats context when skill loads, detailed content always loaded

✅ **Good:**
```
skill-name/
├── SKILL.md  (1,800 words - core essentials)
└── references/
    ├── patterns.md (2,500 words)
    └── advanced.md (3,700 words)
```

**Why good:** Progressive disclosure, detailed content loaded only when needed

### Mistake 3: Second Person Writing

❌ **Bad:**
```markdown
You should start by reading the configuration file.
You need to validate the input.
You can use the grep tool to search.
```

**Why bad:** Second person, not imperative form

✅ **Good:**
```markdown
Start by reading the configuration file.
Validate the input before processing.
Use the grep tool to search for patterns.
```

**Why good:** Imperative form, direct instructions

### Mistake 4: Missing Resource References

❌ **Bad:**
```markdown
# SKILL.md

[Core content]

[No mention of references/ or examples/]
```

**Why bad:** Claude doesn't know references exist

✅ **Good:**
```markdown
# SKILL.md

[Core content]

## Additional Resources

### Reference Files
- **`references/patterns.md`** - Detailed patterns
- **`references/advanced.md`** - Advanced techniques

### Examples
- **`examples/script.sh`** - Working example
```

**Why good:** Claude knows where to find additional information

## Quick Reference

### Minimal Skill

```
skill-name/
└── SKILL.md
```

Good for: Simple knowledge, no complex resources needed

### Standard Skill (Recommended)

```
skill-name/
├── SKILL.md
├── references/
│   └── detailed-guide.md
└── examples/
    └── working-example.sh
```

Good for: Most plugin skills with detailed documentation

### Complete Skill

```
skill-name/
├── SKILL.md
├── references/
│   ├── patterns.md
│   └── advanced.md
├── examples/
│   ├── example1.sh
│   └── example2.json
└── scripts/
    └── validate.sh
```

Good for: Complex domains with validation utilities

## Best Practices Summary

✅ **DO:**
- Use third-person in description ("This skill should be used when...")
- Include specific trigger phrases ("create X", "configure Y")
- Keep SKILL.md lean (1,500-2,000 words)
- Use progressive disclosure (move details to references/)
- Write in imperative/infinitive form
- Reference supporting files clearly
- Provide working examples
- Create utility scripts for common operations
- Study plugin-dev's skills as templates

❌ **DON'T:**
- Use second person anywhere
- Have vague trigger conditions
- Put everything in SKILL.md (>3,000 words without references/)
- Write in second person ("You should...")
- Leave resources unreferenced
- Include broken or incomplete examples
- Skip validation

## Additional Resources

### Study These Skills

Plugin-dev's skills demonstrate best practices:
- `../hook-development/` - Progressive disclosure, utilities
- `../agent-development/` - AI-assisted creation, references
- `../mcp-integration/` - Comprehensive references
- `../plugin-settings/` - Real-world examples
- `../command-development/` - Clear critical concepts
- `../plugin-structure/` - Good organization

### Reference Files

For complete skill-creator methodology:
- **`references/skill-creator-original.md`** - Full original skill-creator content

## Implementation Workflow

To create a skill for your plugin:

1. **Understand use cases**: Identify concrete examples of skill usage
2. **Plan resources**: Determine what scripts/references/examples needed
3. **Create structure**: `mkdir -p skills/skill-name/{references,examples,scripts}`
4. **Write SKILL.md**:
   - Frontmatter with third-person description and trigger phrases
   - Lean body (1,500-2,000 words) in imperative form
   - Reference supporting files
5. **Add resources**: Create references/, examples/, scripts/ as needed
6. **Validate**: Check description, writing style, organization
7. **Test**: Verify skill loads on expected triggers
8. **Iterate**: Improve based on usage

Focus on strong trigger descriptions, progressive disclosure, and imperative writing style for effective skills that load when needed and provide targeted guidance.
