---
name: skill-creator
description: Guide for creating effective skills. This skill should be used when users want to create a new skill (or update an existing skill) that extends Claude's capabilities with specialized knowledge, workflows, or tool integrations.
license: Complete terms in LICENSE.txt
---

# Skill Creator

This skill provides guidance for creating effective skills.

## About Skills

Skills are modular, self-contained packages that extend Claude's capabilities by providing
specialized knowledge, workflows, and tools. Think of them as "onboarding guides" for specific
domains or tasks—they transform Claude from a general-purpose agent into a specialized agent
equipped with procedural knowledge that no model can fully possess.

### What Skills Provide

1. Specialized workflows - Multi-step procedures for specific domains
2. Tool integrations - Instructions for working with specific file formats or APIs
3. Domain expertise - Company-specific knowledge, schemas, business logic
4. Bundled resources - Scripts, references, and assets for complex and repetitive tasks

### Anatomy of a Skill

Every skill consists of a required SKILL.md file and optional bundled resources:

```
skill-name/
├── SKILL.md (required)
│   ├── YAML frontmatter metadata (required)
│   │   ├── name: (required)
│   │   └── description: (required)
│   └── Markdown instructions (required)
└── Bundled Resources (optional)
    ├── scripts/          - Executable code (Python/Bash/etc.)
    ├── references/       - Documentation intended to be loaded into context as needed
    └── assets/           - Files used in output (templates, icons, fonts, etc.)
```

#### SKILL.md (required)

**Metadata Quality:** The `name` and `description` in YAML frontmatter determine when Claude will use the skill. Be specific about what the skill does and when to use it. Use the third-person (e.g. "This skill should be used when..." instead of "Use this skill when...").

#### Bundled Resources (optional)

##### Scripts (`scripts/`)

Executable code (Python/Bash/etc.) for tasks that require deterministic reliability or are repeatedly rewritten.

- **When to include**: When the same code is being rewritten repeatedly or deterministic reliability is needed
- **Example**: `scripts/rotate_pdf.py` for PDF rotation tasks
- **Benefits**: Token efficient, deterministic, may be executed without loading into context
- **Note**: Scripts may still need to be read by Claude for patching or environment-specific adjustments

##### References (`references/`)

Documentation and reference material intended to be loaded as needed into context to inform Claude's process and thinking.

- **When to include**: For documentation that Claude should reference while working
- **Examples**: `references/finance.md` for financial schemas, `references/mnda.md` for company NDA template, `references/policies.md` for company policies, `references/api_docs.md` for API specifications
- **Use cases**: Database schemas, API documentation, domain knowledge, company policies, detailed workflow guides
- **Benefits**: Keeps SKILL.md lean, loaded only when Claude determines it's needed
- **Best practice**: If files are large (>10k words), include grep search patterns in SKILL.md
- **Avoid duplication**: Information should live in either SKILL.md or references files, not both. Prefer references files for detailed information unless it's truly core to the skill—this keeps SKILL.md lean while making information discoverable without hogging the context window. Keep only essential procedural instructions and workflow guidance in SKILL.md; move detailed reference material, schemas, and examples to references files.

##### Assets (`assets/`)

Files not intended to be loaded into context, but rather used within the output Claude produces.

- **When to include**: When the skill needs files that will be used in the final output
- **Examples**: `assets/logo.png` for brand assets, `assets/slides.pptx` for PowerPoint templates, `assets/frontend-template/` for HTML/React boilerplate, `assets/font.ttf` for typography
- **Use cases**: Templates, images, icons, boilerplate code, fonts, sample documents that get copied or modified
- **Benefits**: Separates output resources from documentation, enables Claude to use files without loading them into context

### Progressive Disclosure Design Principle

Skills use a three-level loading system to manage context efficiently:

1. **Metadata (name + description)** - Always in context (~100 words)
2. **SKILL.md body** - When skill triggers (<5k words)
3. **Bundled resources** - As needed by Claude (Unlimited*)

*Unlimited because scripts can be executed without reading into context window.

## Skill Creation Process

To create a skill, follow the "Skill Creation Process" in order, skipping steps only if there is a clear reason why they are not applicable.

### Step 1: Understanding the Skill with Concrete Examples

Skip this step only when the skill's usage patterns are already clearly understood. It remains valuable even when working with an existing skill.

To create an effective skill, clearly understand concrete examples of how the skill will be used. This understanding can come from either direct user examples or generated examples that are validated with user feedback.

For example, when building an image-editor skill, relevant questions include:

- "What functionality should the image-editor skill support? Editing, rotating, anything else?"
- "Can you give some examples of how this skill would be used?"
- "I can imagine users asking for things like 'Remove the red-eye from this image' or 'Rotate this image'. Are there other ways you imagine this skill being used?"
- "What would a user say that should trigger this skill?"

To avoid overwhelming users, avoid asking too many questions in a single message. Start with the most important questions and follow up as needed for better effectiveness.

Conclude this step when there is a clear sense of the functionality the skill should support.

### Step 2: Planning the Reusable Skill Contents

To turn concrete examples into an effective skill, analyze each example by:

1. Considering how to execute on the example from scratch
2. Identifying what scripts, references, and assets would be helpful when executing these workflows repeatedly

Example: When building a `pdf-editor` skill to handle queries like "Help me rotate this PDF," the analysis shows:

1. Rotating a PDF requires re-writing the same code each time
2. A `scripts/rotate_pdf.py` script would be helpful to store in the skill

Example: When designing a `frontend-webapp-builder` skill for queries like "Build me a todo app" or "Build me a dashboard to track my steps," the analysis shows:

1. Writing a frontend webapp requires the same boilerplate HTML/React each time
2. An `assets/hello-world/` template containing the boilerplate HTML/React project files would be helpful to store in the skill

Example: When building a `big-query` skill to handle queries like "How many users have logged in today?" the analysis shows:

1. Querying BigQuery requires re-discovering the table schemas and relationships each time
2. A `references/schema.md` file documenting the table schemas would be helpful to store in the skill

To establish the skill's contents, analyze each concrete example to create a list of the reusable resources to include: scripts, references, and assets.

### Step 3: Initializing the Skill

At this point, it is time to actually create the skill.

Skip this step only if the skill being developed already exists, and iteration or packaging is needed. In this case, continue to the next step.

When creating a new skill from scratch, always run the `init_skill.py` script. The script conveniently generates a new template skill directory that automatically includes everything a skill requires, making the skill creation process much more efficient and reliable.

Usage:

```bash
scripts/init_skill.py <skill-name> --path <output-directory>
```

The script:

- Creates the skill directory at the specified path
- Generates a SKILL.md template with proper frontmatter and TODO placeholders
- Creates example resource directories: `scripts/`, `references/`, and `assets/`
- Adds example files in each directory that can be customized or deleted

After initialization, customize or remove the generated SKILL.md and example files as needed.

### Step 4: Edit the Skill

When editing the (newly-generated or existing) skill, remember that the skill is being created for another instance of Claude to use. Focus on including information that would be beneficial and non-obvious to Claude. Consider what procedural knowledge, domain-specific details, or reusable assets would help another Claude instance execute these tasks more effectively.

#### Start with Reusable Skill Contents

To begin implementation, start with the reusable resources identified above: `scripts/`, `references/`, and `assets/` files. Note that this step may require user input. For example, when implementing a `brand-guidelines` skill, the user may need to provide brand assets or templates to store in `assets/`, or documentation to store in `references/`.

Also, delete any example files and directories not needed for the skill. The initialization script creates example files in `scripts/`, `references/`, and `assets/` to demonstrate structure, but most skills won't need all of them.

#### Update SKILL.md

**Writing Style:** Write the entire skill using **imperative/infinitive form** (verb-first instructions), not second person. Use objective, instructional language (e.g., "To accomplish X, do Y" rather than "You should do X" or "If you need to do X"). This maintains consistency and clarity for AI consumption.

To complete SKILL.md, answer the following questions:

1. What is the purpose of the skill, in a few sentences?
2. When should the skill be used?
3. In practice, how should Claude use the skill? All reusable skill contents developed above should be referenced so that Claude knows how to use them.

### Step 5: Packaging a Skill

Once the skill is ready, it should be packaged into a distributable zip file that gets shared with the user. The packaging process automatically validates the skill first to ensure it meets all requirements:

```bash
scripts/package_skill.py <path/to/skill-folder>
```

Optional output directory specification:

```bash
scripts/package_skill.py <path/to/skill-folder> ./dist
```

The packaging script will:

1. **Validate** the skill automatically, checking:
   - YAML frontmatter format and required fields
   - Skill naming conventions and directory structure
   - Description completeness and quality
   - File organization and resource references

2. **Package** the skill if validation passes, creating a zip file named after the skill (e.g., `my-skill.zip`) that includes all files and maintains the proper directory structure for distribution.

If validation fails, the script will report the errors and exit without creating a package. Fix any validation errors and run the packaging command again.

### Step 6: Iterate

After testing the skill, users may request improvements. Often this happens right after using the skill, with fresh context of how the skill performed.

**Iteration workflow:**
1. Use the skill on real tasks
2. Notice struggles or inefficiencies
3. Identify how SKILL.md or bundled resources should be updated
4. Implement changes and test again
